---
title: Commerce agent
url: https://platform.claude.com/docs/en/about-claude/use-case-guides/commerce-agents
description: Build a shopping agent and a merchant agent on Claude using Claude for commerce, an open-source blueprint with working implementations on the Messages API, the Claude Agent SDK, and Claude Managed Agents.
---

This guide shows how to build commerce agents on Claude: a shopping agent that customers use inside your app, and a merchant agent for the people running the store, whether that is the business’s own operations staff or the sellers on its platform. It does that through Claude for commerce, an open-source blueprint that includes the following:

* A working implementation of each agent on the [Messages API](https://platform.claude.com/docs/en/build-with-claude/working-with-messages), the [Claude Agent SDK](https://code.claude.com/docs/en/agent-sdk/overview), and [Claude Managed Agents](https://platform.claude.com/docs/en/managed-agents/overview)
* Runnable examples for retail, travel, telecom, and entertainment
* A Claude Code plugin that scaffolds the same design against your own systems

The code, setup instructions, and safety documentation are in the [Claude for commerce repository on GitHub](https://github.com/anthropics/commerce-agents). For how the agents are built and why, including the single-agent-with-skills design, UI components as tools, harness-enforced safety, prompt caching, memory, and evals, read the engineering post [A guide to the anatomy of effective commerce agents](https://claude.com/blog/the-anatomy-of-effective-commerce-agents).

<Note>
  The blueprint is a reference implementation to fork and adapt, not a supported product or hosted service.
</Note>

## The shopping agent

The shopping agent lives inside your app and reaches your systems through a single backend interface that you implement over your catalog, cart, preferences, order, policy, and fulfillment services. No method on that interface places an order or moves money. In a conversation the agent can:

* Search the catalog, compare finalists, and turn a described need into a shortlist and a recommendation.
* Plan a coordinated set of items toward a goal such as a trip, an event, or a room, and fit it to a budget.
* Show products, comparisons, plans, order status, and the cart as UI components rendered in the conversation.
* Fill the cart and hand off to your checkout.
* Answer order, delivery, return, and policy questions from your own order and policy systems.
* Remember what a customer asks it to remember and apply it in later sessions.

Five skills load on demand to cover search and discovery, purchase research, planning toward a goal, customer care, and memory and personalization. Rules the agent needs on most turns, such as grounding, cart and checkout semantics, and presentation, live in the system prompt instead.

The agent states products, prices, availability, and store terms only from tool results in the conversation, and cart writes accept only product IDs that a catalog or order tool returned in that session. Checkout stages a summary the customer confirms in your app. If you use a hosted checkout, your back end returns its URL and the host renders it without passing it through the model.

## The merchant agent

The merchant agent supports the people running the store. It reaches your analytics, catalog, inventory, pricing, and campaign systems through its own backend interface, and it can:

* Explain how the business is doing: why a metric moved, which segment drove it, and pace against a comparable period. An optional analysis delegate runs read-only queries under a time and size budget.
* Present a daily digest of what needs attention, including low stock, slow movers, and order exceptions.
* Improve listing content and fix catalog data from material the operator supplies.
* Recommend price changes and promotions within the store’s guardrails, with a margin preview.
* Draft marketing campaigns with audiences, placements, and budget.

Its five skills cover performance insights, inventory and operations, catalog and listings, pricing and promotions, and marketing campaigns.

Every write the merchant agent proposes, whether a listing update, a price change, an inventory action, a promotion, or a campaign, is a staged change with a server-generated ID that the operator sees as a preview card. Guardrails such as maximum price move, promotion depth, restock size, campaign budget, and protected fields are checked when the change is staged and again when it is applied. The change applies only after a person approves it outside the conversation: a button in the merchant portal on the Messages API path, a confirmation prompt in the Agent SDK console, or an [always-ask permission policy](https://platform.claude.com/docs/en/managed-agents/permission-policies) on the apply tool on Claude Managed Agents. An approval typed in chat approves nothing.

## Vertical examples

Each example includes a customer storefront and a merchant portal over fictional data.

| Vertical | Storefront | Merchant portal |
| ----- | ----- | ----- |
| Retail | Search, comparison, plans, cart, checkout, and memory over the built-in components | Daily digest, staged restocks and listing fixes, and the analysis delegate over a SQL view |
| Travel | Date-bound inventory and an itinerary component | Occupancy calendar and date-window rate moves |
| Telecom | Account context, a plan matrix, and server-authored fee disclosures | Plan mix, price moves that state the lines affected, and protected regulated fees |
| Entertainment | Timed holds, waitlists, transfers, a venue map, and all-in fee disclosures | Event pacing, hold releases that add real capacity, and fee-preserving price moves |

## Where it runs

The Messages API and Agent SDK runtimes run against the Claude API, [Amazon Bedrock](https://platform.claude.com/docs/en/build-with-claude/claude-in-amazon-bedrock), [Claude Models on Google Cloud (Google managed)](https://platform.claude.com/docs/en/build-with-claude/claude-models-on-google-cloud/google-managed), or [Microsoft Foundry](https://platform.claude.com/docs/en/build-with-claude/claude-in-microsoft-foundry), or through your own gateway. The Claude Managed Agents path runs on the Claude API. The repository’s deployment guide shows where each path selects its platform and which model ID format each expects.

## Build your own with the Claude Code plugin

The blueprint ships with a [Claude Code](https://code.claude.com/docs/en/overview) plugin that reads the cloned repository as its reference and builds an agent against your own systems. Its four commands cover the path from nothing to a tested agent:

| Command | What it does |
| ----- | ----- |
| `/scaffold-commerce-agent` | Interviews you about your stack, plays the plan back, and scaffolds a shopping agent, a merchant agent, or both on the reference packages |
| `/add-commerce-flow` | Adds one flow to an existing agent by copying its skill, wiring the tools it calls, and writing its first eval cases |
| `/author-commerce-evals` | Builds an eval suite with a runner, the first cases against your own catalog, and a replay gate for CI |
| `/review-commerce-agent` | Maps an agent you already run, compares it with the reference, and converts the parts you pick |

The plugin also carries six skills on the architecture, prompt caching, UI as tools, trust and safety, evals, and merchant operations, which load whenever a Claude Code conversation matches them. Installation instructions are in the repository README.

To adapt the reference by hand instead, implement the shopping or merchant backend interface over your services, switch off the systems you don’t have with the configuration flags so their tools and prompt lines drop out, and set your brand name, assistant name, and voice. The repository’s backend guide walks through identity and credentials, ordered flows, checkout hand-off, and products with options. A pilot can implement search and product details and stub the rest.

## Get started

<CardGroup cols={2}>
  <Card title="Claude for commerce on GitHub" icon="github-logo" href="https://github.com/anthropics/commerce-agents">
    Clone the blueprint and run both agents locally.
  </Card>

  <Card title="A guide to the anatomy of effective commerce agents" icon="book" href="https://claude.com/blog/the-anatomy-of-effective-commerce-agents">
    Read how the agents are built and why.
  </Card>
</CardGroup>