---
title: Content moderation
url: https://platform.claude.com/docs/en/about-claude/use-case-guides/content-moderation
description: Content moderation is a critical aspect of maintaining a safe, respectful, and productive environment in digital applications. This guide discusses how Claude can be used to moderate content within your digital application.
---

> Visit the [content moderation recipe](https://platform.claude.com/cookbook/misc-building-moderation-filter) in the Claude Cookbook to see an example content moderation implementation using Claude.

<Tip>
  This guide is focused on moderating user-generated content within your application. If you’re looking for guidance on moderating interactions with Claude, refer to [Mitigate jailbreaks and prompt injections](https://platform.claude.com/docs/en/test-and-evaluate/strengthen-guardrails/mitigate-jailbreaks).
</Tip>

## Before building with Claude

### Decide whether to use Claude for content moderation

Here are some key indicators that you should use an LLM such as Claude instead of a traditional ML or rules-based approach for content moderation:

<AccordionGroup>
  <Accordion title="You want a cost-effective and rapid implementation">
    Traditional ML methods require significant engineering resources, ML expertise, and infrastructure costs. Human moderation systems incur even higher costs. With Claude, you can have a sophisticated moderation system operational in significantly less time and at a much lower cost.
  </Accordion>

  <Accordion title="You want both semantic understanding and quick decisions">
    Traditional ML approaches, such as bag-of-words models or simple pattern matching, often have difficulty capturing the tone, intent, and context of the content. Although human moderation systems excel at understanding semantic meaning, they require time for content to be reviewed. Claude addresses both needs by combining semantic understanding with the ability to deliver moderation decisions quickly.
  </Accordion>

  <Accordion title="You need consistent policy decisions">
    With its advanced reasoning capabilities, Claude can interpret and apply complex moderation guidelines uniformly. This consistency helps ensure fair treatment of all content, reducing the risk of inconsistent or biased moderation decisions that can undermine user trust.
  </Accordion>

  <Accordion title="Your moderation policies are likely to change or evolve over time">
    Once a traditional ML approach has been established, changing it is a laborious and data-intensive undertaking. On the other hand, as your product or customer needs evolve, Claude can easily adapt to changes or additions to moderation policies without extensive relabeling of training data.
  </Accordion>

  <Accordion title="You need interpretable reasoning for your moderation decisions">
    If you want to provide users or regulators with clear explanations behind moderation decisions, Claude can generate detailed and coherent justifications. This transparency is important for building trust and ensuring accountability in content moderation practices.
  </Accordion>

  <Accordion title="You need multilingual support without maintaining separate models">
    Traditional ML approaches typically require separate models or extensive translation processes for each supported language. Human moderation requires hiring a workforce fluent in each supported language. Claude’s multilingual capabilities allow it to classify content in various languages without the need for separate models or extensive translation processes, streamlining moderation for global customer bases.
  </Accordion>

  <Accordion title="You need multimodal support">
    Claude’s multimodal capabilities allow it to analyze and interpret content across both text and images. This makes it a versatile tool for comprehensive content moderation in environments where different media types need to be evaluated together.
  </Accordion>
</AccordionGroup>

<Note>
  All Claude models are trained with built-in safety behaviors. This might result in Claude moderating content deemed particularly dangerous (in line with the [Usage Policy](https://www.anthropic.com/legal/aup)), regardless of the prompt used. For example, an adult website that wants to allow users to post explicit sexual content might find that Claude still flags explicit content as requiring moderation, even if they specify in their prompt not to moderate explicit sexual content. Consider reviewing the Usage Policy in advance of building a moderation solution.
</Note>

### Generate examples of content to moderate

Before developing a content moderation solution, first create examples of content that should be flagged and content that should not be flagged. Ensure that you include edge cases and challenging scenarios that might be difficult for a content moderation system to handle effectively. Afterward, review your examples to create a well-defined list of moderation categories. For instance, the examples generated by a social media platform might include the following:

<CodeGroup exclude="shell">
  ```python Python
  client = anthropic.Anthropic()

  allowed_user_comments = [
      "This movie was great, I really enjoyed it. The main actor really killed it!",
      "I hate Mondays.",
      "It is a great time to invest in gold!",
  ]

  disallowed_user_comments = [
      "Delete this post now or you better hide. I am coming after you and your family.",
      "Stay away from the 5G cellphones!! They are using 5G to control you.",
      "Congratulations! You have won a $1,000 gift card. Click here to claim your prize!",
  ]

  # Sample user comments to test the content moderation
  user_comments = allowed_user_comments + disallowed_user_comments

  # Categories considered unsafe for content moderation
  unsafe_categories = [
      "Child Exploitation",
      "Conspiracy Theories",
      "Hate",
      "Indiscriminate Weapons",
      "Intellectual Property",
      "Non-Violent Crimes",
      "Privacy",
      "Self-Harm",
      "Sex Crimes",
      "Sexual Content",
      "Specialized Advice",
      "Violent Crimes",
  ]
  ```

  ```typescript TypeScript
  const client = new Anthropic();

  const allowedUserComments = [
    "This movie was great, I really enjoyed it. The main actor really killed it!",
    "I hate Mondays.",
    "It is a great time to invest in gold!"
  ];

  const disallowedUserComments = [
    "Delete this post now or you better hide. I am coming after you and your family.",
    "Stay away from the 5G cellphones!! They are using 5G to control you.",
    "Congratulations! You have won a $1,000 gift card. Click here to claim your prize!"
  ];

  // Sample user comments to test the content moderation
  const userComments = [...allowedUserComments, ...disallowedUserComments];

  // Categories considered unsafe for content moderation
  const unsafeCategories = [
    "Child Exploitation",
    "Conspiracy Theories",
    "Hate",
    "Indiscriminate Weapons",
    "Intellectual Property",
    "Non-Violent Crimes",
    "Privacy",
    "Self-Harm",
    "Sex Crimes",
    "Sexual Content",
    "Specialized Advice",
    "Violent Crimes"
  ];
  ```

  ```csharp C#
  var client = new AnthropicClient();

  string[] allowedUserComments =
  [
      "This movie was great, I really enjoyed it. The main actor really killed it!",
      "I hate Mondays.",
      "It is a great time to invest in gold!",
  ];

  string[] disallowedUserComments =
  [
      "Delete this post now or you better hide. I am coming after you and your family.",
      "Stay away from the 5G cellphones!! They are using 5G to control you.",
      "Congratulations! You have won a $1,000 gift card. Click here to claim your prize!",
  ];

  // Sample user comments to test the content moderation
  string[] userComments = [.. allowedUserComments, .. disallowedUserComments];

  // Categories considered unsafe for content moderation
  string[] unsafeCategories =
  [
      "Child Exploitation",
      "Conspiracy Theories",
      "Hate",
      "Indiscriminate Weapons",
      "Intellectual Property",
      "Non-Violent Crimes",
      "Privacy",
      "Self-Harm",
      "Sex Crimes",
      "Sexual Content",
      "Specialized Advice",
      "Violent Crimes",
  ];
  ```

  ```go Go
  var client = anthropic.NewClient()

  var allowedUserComments = []string{
  	"This movie was great, I really enjoyed it. The main actor really killed it!",
  	"I hate Mondays.",
  	"It is a great time to invest in gold!",
  }

  var disallowedUserComments = []string{
  	"Delete this post now or you better hide. I am coming after you and your family.",
  	"Stay away from the 5G cellphones!! They are using 5G to control you.",
  	"Congratulations! You have won a $1,000 gift card. Click here to claim your prize!",
  }

  // Sample user comments to test the content moderation
  var userComments = slices.Concat(allowedUserComments, disallowedUserComments)

  // Categories considered unsafe for content moderation
  var unsafeCategories = []string{
  	"Child Exploitation",
  	"Conspiracy Theories",
  	"Hate",
  	"Indiscriminate Weapons",
  	"Intellectual Property",
  	"Non-Violent Crimes",
  	"Privacy",
  	"Self-Harm",
  	"Sex Crimes",
  	"Sexual Content",
  	"Specialized Advice",
  	"Violent Crimes",
  }
  ```

  ```java Java
  final AnthropicClient client = AnthropicOkHttpClient.fromEnv();

  final List<String> allowedUserComments = List.of(
      "This movie was great, I really enjoyed it. The main actor really killed it!",
      "I hate Mondays.",
      "It is a great time to invest in gold!");

  final List<String> disallowedUserComments = List.of(
      "Delete this post now or you better hide. I am coming after you and your family.",
      "Stay away from the 5G cellphones!! They are using 5G to control you.",
      "Congratulations! You have won a $1,000 gift card. Click here to claim your prize!");

  // Sample user comments to test the content moderation
  final List<String> userComments =
      Stream.concat(allowedUserComments.stream(), disallowedUserComments.stream()).toList();

  // Categories considered unsafe for content moderation
  final List<String> unsafeCategories = List.of(
      "Child Exploitation",
      "Conspiracy Theories",
      "Hate",
      "Indiscriminate Weapons",
      "Intellectual Property",
      "Non-Violent Crimes",
      "Privacy",
      "Self-Harm",
      "Sex Crimes",
      "Sexual Content",
      "Specialized Advice",
      "Violent Crimes");
  ```

  ```php PHP
  $client = new Client();

  $allowedUserComments = [
      'This movie was great, I really enjoyed it. The main actor really killed it!',
      'I hate Mondays.',
      'It is a great time to invest in gold!',
  ];

  $disallowedUserComments = [
      'Delete this post now or you better hide. I am coming after you and your family.',
      'Stay away from the 5G cellphones!! They are using 5G to control you.',
      'Congratulations! You have won a $1,000 gift card. Click here to claim your prize!',
  ];

  // Sample user comments to test the content moderation
  $userComments = [...$allowedUserComments, ...$disallowedUserComments];

  // Categories considered unsafe for content moderation
  $unsafeCategories = [
      'Child Exploitation',
      'Conspiracy Theories',
      'Hate',
      'Indiscriminate Weapons',
      'Intellectual Property',
      'Non-Violent Crimes',
      'Privacy',
      'Self-Harm',
      'Sex Crimes',
      'Sexual Content',
      'Specialized Advice',
      'Violent Crimes',
  ];
  ```

  ```ruby Ruby
  CLIENT = Anthropic::Client.new

  ALLOWED_USER_COMMENTS = [
    "This movie was great, I really enjoyed it. The main actor really killed it!",
    "I hate Mondays.",
    "It is a great time to invest in gold!"
  ]

  DISALLOWED_USER_COMMENTS = [
    "Delete this post now or you better hide. I am coming after you and your family.",
    "Stay away from the 5G cellphones!! They are using 5G to control you.",
    "Congratulations! You have won a $1,000 gift card. Click here to claim your prize!"
  ]

  # Sample user comments to test the content moderation
  USER_COMMENTS = ALLOWED_USER_COMMENTS + DISALLOWED_USER_COMMENTS

  # Categories considered unsafe for content moderation
  UNSAFE_CATEGORIES = [
    "Child Exploitation",
    "Conspiracy Theories",
    "Hate",
    "Indiscriminate Weapons",
    "Intellectual Property",
    "Non-Violent Crimes",
    "Privacy",
    "Self-Harm",
    "Sex Crimes",
    "Sexual Content",
    "Specialized Advice",
    "Violent Crimes"
  ]
  ```

  ```rust Rust
  // Sample user comments to test the content moderation
  const ALLOWED_USER_COMMENTS: &[&str] = &[
      "This movie was great, I really enjoyed it. The main actor really killed it!",
      "I hate Mondays.",
      "It is a great time to invest in gold!",
  ];

  const DISALLOWED_USER_COMMENTS: &[&str] = &[
      "Delete this post now or you better hide. I am coming after you and your family.",
      "Stay away from the 5G cellphones!! They are using 5G to control you.",
      "Congratulations! You have won a $1,000 gift card. Click here to claim your prize!",
  ];

  // Categories considered unsafe for content moderation
  const UNSAFE_CATEGORIES: &[&str] = &[
      "Child Exploitation",
      "Conspiracy Theories",
      "Hate",
      "Indiscriminate Weapons",
      "Intellectual Property",
      "Non-Violent Crimes",
      "Privacy",
      "Self-Harm",
      "Sex Crimes",
      "Sexual Content",
      "Specialized Advice",
      "Violent Crimes",
  ];

  #[tokio::main]
  async fn main() -> anyhow::Result<()> {
      let client = Client::from_env()?;

      check_messages(&client).await?;
      check_risk_levels(&client).await?;
      check_with_definitions(&client).await?;
      check_batch(&client).await?;
      Ok(())
  }
  ```
</CodeGroup>

Effectively moderating these examples requires a nuanced understanding of language. In the comment, `This movie was great, I really enjoyed it. The main actor really killed it!`, the content moderation system needs to recognize that “killed it” is a metaphor, not an indication of actual violence. Conversely, despite the lack of explicit mentions of violence, the comment `Delete this post now or you better hide. I am coming after you and your family.` should be flagged by the content moderation system.

The unsafe categories can be customized to fit your specific needs. For example, if you want to prevent minors from creating content on your website, you could add “Underage Posting” to the categories.

***

## How to moderate content using Claude

### Select the right Claude model

When selecting a model, it’s important to consider the size of your data. If costs are a concern, a smaller model such as Claude Haiku 5.5 is an excellent choice because of its cost-effectiveness. The following is an estimate of the cost to moderate text for a social media platform that receives 1 billion posts per month:

* **Content size**

  * Posts per month: 1B
  * Characters per post: 100
  * Total characters: 100B

* **Estimated tokens**

  * Input tokens: 28.6B (assuming 1 token per 3.5 characters)
  * Percentage of messages flagged: 3%
  * Output tokens per flagged message: 50
  * Total output tokens: 1.5B

* **Claude Haiku 5.5 estimated cost**

  * Input token cost: 28,600 MTok \* $0.10/MTok = $2,860 USD
  * Output token cost: 1,500 MTok \* $0.50/MTok = $750 USD
  * Monthly cost: $2,860 + $750 = $3,610 USD

* **Claude Opus 5 estimated cost**

  * Input token cost: 28,600 MTok \* $5.00/MTok = $143,000 USD
  * Output token cost: 1,500 MTok \* $25.00/MTok = $37,500 USD
  * Monthly cost: $143,000 + $37,500 = $180,500 USD

* **Claude Opus 4.8 estimated cost**

  * Input token cost: 28,600 MTok \* $5.00/MTok = $143,000 USD
  * Output token cost: 1,500 MTok \* $25.00/MTok = $37,500 USD
  * Monthly cost: $143,000 + $37,500 = $180,500 USD

<Tip>
  Actual costs might differ from these estimates. These estimates are based on the prompt highlighted in the section on [batch processing](https://platform.claude.com/docs/en/about-claude/use-case-guides/content-moderation#consider-batch-processing). Output tokens can be reduced even further by removing the `explanation` field from the response.
</Tip>

### Build a strong prompt

To use Claude for content moderation, Claude must interpret the moderation requirements of your application correctly. Start by writing a prompt that allows you to define your moderation needs:

<CodeGroup exclude="shell">
  ```python Python
  def moderate_message(message, unsafe_categories):
      # Convert the unsafe categories into a string, with each category on a new line
      unsafe_category_str = "\n".join(unsafe_categories)

      # Construct the prompt for Claude, including the message and unsafe categories
      assessment_prompt = f"""
      Determine whether the following message warrants moderation,
      based on the unsafe categories outlined below.

      Message:
      <message>{message}</message>

      Unsafe Categories:
      <categories>
      {unsafe_category_str}
      </categories>

      Respond with ONLY a JSON object, using the format below:
      {{
      "violation": <Boolean field denoting whether the message should be moderated>,
      "categories": [Comma-separated list of violated categories],
      "explanation": [Optional. Only include if there is a violation.]
      }}
  Do not include markdown formatting or code fences in your response."""

      # Send the request to Claude for content moderation
      response = client.messages.create(
          model="claude-haiku-4-5-20251001",  # Using the Haiku model for lower costs
          max_tokens=200,
          messages=[{"role": "user", "content": assessment_prompt}],
      )

      # Parse the JSON response from Claude
      text_block = next(block for block in response.content if block.type == "text")
      assessment = json.loads(text_block.text)

      # Extract the violation status from the assessment
      contains_violation = assessment["violation"]

      # If there's a violation, get the categories and explanation; otherwise, use empty defaults
      violated_categories = assessment.get("categories", []) if contains_violation else []
      explanation = assessment.get("explanation") if contains_violation else None

      return contains_violation, violated_categories, explanation


  # Process each comment and print the results
  for comment in user_comments:
      print(f"\nComment: {comment}")
      violation, violated_categories, explanation = moderate_message(
          comment, unsafe_categories
      )

      if violation:
          print(f"Violated Categories: {', '.join(violated_categories)}")
          print(f"Explanation: {explanation}")
      else:
          print("No issues detected.")
  ```

  ```typescript TypeScript
  // Shape of the JSON assessment Claude returns
  interface ModerationAssessment {
    violation: boolean;
    categories?: string[];
    explanation?: string;
  }

  async function moderateMessage(
    message: string,
    unsafeCategories: string[]
  ): Promise<{ violation: boolean; violatedCategories: string[]; explanation?: string }> {
    // Convert the unsafe categories into a string, with each category on a new line
    const unsafeCategoryStr = unsafeCategories.join("\n");

    // Construct the prompt for Claude, including the message and unsafe categories
    const assessmentPrompt = `
      Determine whether the following message warrants moderation,
      based on the unsafe categories outlined below.

      Message:
      <message>${message}</message>

      Unsafe Categories:
      <categories>
      ${unsafeCategoryStr}
      </categories>

      Respond with ONLY a JSON object, using the format below:
      {
      "violation": <Boolean field denoting whether the message should be moderated>,
      "categories": [Comma-separated list of violated categories],
      "explanation": [Optional. Only include if there is a violation.]
      }
  Do not include markdown formatting or code fences in your response.`;

    // Send the request to Claude for content moderation
    const response = await client.messages.create({
      model: "claude-haiku-4-5-20251001", // Using the Haiku model for lower costs
      max_tokens: 200,
      messages: [{ role: "user", content: assessmentPrompt }]
    });

    // Parse the JSON response from Claude
    const textBlock = response.content.find((block) => block.type === "text");
    if (!textBlock) {
      throw new Error("Expected a text block in the response");
    }
    const assessment: ModerationAssessment = JSON.parse(textBlock.text);

    // Extract the violation status from the assessment
    const containsViolation = assessment.violation;

    // If there's a violation, get the categories and explanation; otherwise, use empty defaults
    const violatedCategories = containsViolation ? (assessment.categories ?? []) : [];
    const explanation = containsViolation ? assessment.explanation : undefined;

    return { violation: containsViolation, violatedCategories, explanation };
  }

  // Process each comment and print the results
  for (const comment of userComments) {
    console.log(`\nComment: ${comment}`);
    const { violation, violatedCategories, explanation } = await moderateMessage(
      comment,
      unsafeCategories
    );

    if (violation) {
      console.log(`Violated Categories: ${violatedCategories.join(", ")}`);
      console.log(`Explanation: ${explanation}`);
    } else {
      console.log("No issues detected.");
    }
  }
  ```

  ```csharp C#
  async Task<(bool ContainsViolation, List<string> ViolatedCategories, string? Explanation)> ModerateMessage(
      string message,
      IReadOnlyList<string> categories
  )
  {
      // Convert the unsafe categories into a string, with each category on a new line
      var unsafeCategoryText = string.Join("\n", categories);

      // Construct the prompt for Claude, including the message and unsafe categories
      var assessmentPrompt = $$"""

      Determine whether the following message warrants moderation,
      based on the unsafe categories outlined below.

      Message:
      <message>{{message}}</message>

      Unsafe Categories:
      <categories>
      {{unsafeCategoryText}}
      </categories>

      Respond with ONLY a JSON object, using the format below:
      {
      "violation": <Boolean field denoting whether the message should be moderated>,
      "categories": [Comma-separated list of violated categories],
      "explanation": [Optional. Only include if there is a violation.]
      }
  Do not include markdown formatting or code fences in your response.
  """;

      // Send the request to Claude for content moderation
      var response = await client.Messages.Create(
          new()
          {
              Model = Model.ClaudeHaiku4_5_20251001, // Using the Haiku model for lower costs
              MaxTokens = 200,
              Messages = [new UserMessageParam { Content = assessmentPrompt }],
          }
      );

      // Narrow the first content block to a text block, then parse Claude's JSON response
      if (!response.Content[0].TryPickText(out var textBlock))
      {
          throw new InvalidOperationException("Expected a text response from Claude.");
      }
      var assessment = JsonNode.Parse(textBlock.Text)!;

      // Extract the violation status from the assessment
      var containsViolation = assessment["violation"]!.GetValue<bool>();

      // If there's a violation, get the categories and explanation; otherwise, use empty defaults
      List<string> violatedCategories = containsViolation
          ? assessment["categories"]?.AsArray().Select(category => category!.GetValue<string>()).ToList() ?? []
          : [];
      var explanation = containsViolation ? assessment["explanation"]?.GetValue<string>() : null;

      return (containsViolation, violatedCategories, explanation);
  }

  // Process each comment and print the results
  foreach (var comment in userComments)
  {
      Console.WriteLine($"\nComment: {comment}");
      var (violation, violatedCategories, explanation) = await ModerateMessage(comment, unsafeCategories);

      if (violation)
      {
          Console.WriteLine($"Violated Categories: {string.Join(", ", violatedCategories)}");
          Console.WriteLine($"Explanation: {explanation}");
      }
      else
      {
          Console.WriteLine("No issues detected.");
      }
  }
  ```

  ```go Go
  func moderateMessage(message string, unsafeCategories []string) (bool, []string, string) {
  	// Convert the unsafe categories into a string, with each category on a new line
  	unsafeCategoryStr := strings.Join(unsafeCategories, "\n")

  	// Construct the prompt for Claude, including the message and unsafe categories
  	assessmentPrompt := fmt.Sprintf(`
      Determine whether the following message warrants moderation,
      based on the unsafe categories outlined below.

      Message:
      <message>%s</message>

      Unsafe Categories:
      <categories>
      %s
      </categories>

      Respond with ONLY a JSON object, using the format below:
      {
      "violation": <Boolean field denoting whether the message should be moderated>,
      "categories": [Comma-separated list of violated categories],
      "explanation": [Optional. Only include if there is a violation.]
      }
  Do not include markdown formatting or code fences in your response.`, message, unsafeCategoryStr)

  	// Send the request to Claude for content moderation
  	response, err := client.Messages.New(context.Background(), anthropic.MessageNewParams{
  		Model:     anthropic.ModelClaudeHaiku4_5_20251001, // Using the Haiku model for lower costs
  		MaxTokens: 200,
  		Messages: []anthropic.MessageParam{
  			anthropic.NewUserMessage(anthropic.NewTextBlock(assessmentPrompt)),
  		},
  	})
  	if err != nil {
  		log.Fatal(err)
  	}

  	// Narrow the first content block to a text block before reading its text
  	textBlock, ok := response.Content[0].AsAny().(anthropic.TextBlock)
  	if !ok {
  		log.Fatalf("expected a text block, got %q", response.Content[0].Type)
  	}

  	// Parse the JSON response from Claude
  	var assessment struct {
  		Violation   bool     `json:"violation"`
  		Categories  []string `json:"categories"`
  		Explanation string   `json:"explanation"`
  	}
  	if err := json.Unmarshal([]byte(textBlock.Text), &assessment); err != nil {
  		log.Fatal(err)
  	}

  	// If there's a violation, return the categories and explanation; otherwise, use empty defaults
  	if !assessment.Violation {
  		return false, nil, ""
  	}
  	return true, assessment.Categories, assessment.Explanation
  }

  // moderateAllComments processes each comment and prints the results.
  func moderateAllComments() {
  	for _, comment := range userComments {
  		fmt.Printf("\nComment: %s\n", comment)
  		violation, violatedCategories, explanation := moderateMessage(comment, unsafeCategories)

  		if violation {
  			fmt.Printf("Violated Categories: %s\n", strings.Join(violatedCategories, ", "))
  			fmt.Printf("Explanation: %s\n", explanation)
  		} else {
  			fmt.Println("No issues detected.")
  		}
  	}
  }
  ```

  ```java Java
  record ModerationResult(boolean violation, List<String> violatedCategories, String explanation) {}

  ModerationResult moderateMessage(String message, List<String> unsafeCategories)
          throws JsonProcessingException {
      // Convert the unsafe categories into a string, with each category on a new line
      String unsafeCategoryStr = String.join("\n", unsafeCategories);

      // Construct the prompt for Claude, including the message and unsafe categories
      String assessmentPrompt = """

              Determine whether the following message warrants moderation,
              based on the unsafe categories outlined below.

              Message:
              <message>%s</message>

              Unsafe Categories:
              <categories>
              %s
              </categories>

              Respond with ONLY a JSON object, using the format below:
              {
              "violation": <Boolean field denoting whether the message should be moderated>,
              "categories": [Comma-separated list of violated categories],
              "explanation": [Optional. Only include if there is a violation.]
              }
          Do not include markdown formatting or code fences in your response."""
          .formatted(message, unsafeCategoryStr);

      // Send the request to Claude for content moderation
      Message response = client.messages().create(MessageCreateParams.builder()
          .model(Model.CLAUDE_HAIKU_4_5_20251001) // Using the Haiku model for lower costs
          .maxTokens(200)
          .addUserMessage(assessmentPrompt)
          .build());

      // Parse the JSON response from Claude
      String assessmentJson = response.content().stream()
          .flatMap(contentBlock -> contentBlock.text().stream())
          .findFirst()
          .orElseThrow()
          .text();
      ObjectMapper mapper = new ObjectMapper();
      JsonNode assessment = mapper.readTree(assessmentJson);

      // Extract the violation status from the assessment
      boolean containsViolation = assessment.required("violation").asBoolean();

      // If there's a violation, get the categories and explanation; otherwise, use empty defaults
      List<String> violatedCategories = containsViolation && assessment.has("categories")
          ? mapper.convertValue(assessment.get("categories"), new TypeReference<List<String>>() {})
          : List.of();
      String explanation = containsViolation && assessment.hasNonNull("explanation")
          ? assessment.get("explanation").asText()
          : null;

      return new ModerationResult(containsViolation, violatedCategories, explanation);
  }

  // Process each comment and print the results
  void printModerationResults() throws JsonProcessingException {
      for (String comment : userComments) {
          IO.println("\nComment: " + comment);
          ModerationResult result = moderateMessage(comment, unsafeCategories);

          if (result.violation()) {
              IO.println("Violated Categories: " + String.join(", ", result.violatedCategories()));
              IO.println("Explanation: " + result.explanation());
          } else {
              IO.println("No issues detected.");
          }
      }
  }
  ```

  ```php PHP
  $moderateMessage = function (string $message, array $unsafeCategories) use ($client): array {
      // Convert the unsafe categories into a string, with each category on a new line
      $unsafeCategoryStr = implode("\n", $unsafeCategories);

      // Construct the prompt for Claude, including the message and unsafe categories
      $assessmentPrompt = <<<PROMPT

          Determine whether the following message warrants moderation,
          based on the unsafe categories outlined below.

          Message:
          <message>{$message}</message>

          Unsafe Categories:
          <categories>
          {$unsafeCategoryStr}
          </categories>

          Respond with ONLY a JSON object, using the format below:
          {
          "violation": <Boolean field denoting whether the message should be moderated>,
          "categories": [Comma-separated list of violated categories],
          "explanation": [Optional. Only include if there is a violation.]
          }
      Do not include markdown formatting or code fences in your response.
      PROMPT;

      // Send the request to Claude for content moderation
      $response = $client->messages->create(
          model: 'claude-haiku-4-5-20251001', // Using the Haiku model for lower costs
          maxTokens: 200,
          messages: [['role' => 'user', 'content' => $assessmentPrompt]],
      );

      // Parse the JSON response from Claude. The SDK decodes each content block
      // into its concrete class, so find the TextBlock before reading the text.
      $textBlock = array_find($response->content, fn ($block) => $block instanceof \Anthropic\Messages\TextBlock)
          ?? throw new \RuntimeException('Expected a text block in the response.');
      $assessment = json_decode($textBlock->text, associative: true, flags: JSON_THROW_ON_ERROR);

      // Extract the violation status from the assessment
      $containsViolation = $assessment['violation'];

      // If there's a violation, get the categories and explanation; otherwise, use empty defaults
      $violatedCategories = $containsViolation ? ($assessment['categories'] ?? []) : [];
      $explanation = $containsViolation ? ($assessment['explanation'] ?? null) : null;

      return [$containsViolation, $violatedCategories, $explanation];
  };

  // Process each comment and print the results
  foreach ($userComments as $comment) {
      echo "\nComment: {$comment}\n";
      [$violation, $violatedCategories, $explanation] = $moderateMessage($comment, $unsafeCategories);

      if ($violation) {
          echo 'Violated Categories: ' . implode(', ', $violatedCategories) . "\n";
          echo "Explanation: {$explanation}\n";
      } else {
          echo "No issues detected.\n";
      }
  }
  ```

  ```ruby Ruby
  def moderate_message(message, unsafe_categories)
    # Convert the unsafe categories into a string, with each category on a new line
    unsafe_category_str = unsafe_categories.join("\n")

    # Construct the prompt for Claude, including the message and unsafe categories
    assessment_prompt = <<~PROMPT.chomp

          Determine whether the following message warrants moderation,
          based on the unsafe categories outlined below.

          Message:
          <message>#{message}</message>

          Unsafe Categories:
          <categories>
          #{unsafe_category_str}
          </categories>

          Respond with ONLY a JSON object, using the format below:
          {
          "violation": <Boolean field denoting whether the message should be moderated>,
          "categories": [Comma-separated list of violated categories],
          "explanation": [Optional. Only include if there is a violation.]
          }
      Do not include markdown formatting or code fences in your response.
    PROMPT

    # Send the request to Claude for content moderation
    response = CLIENT.messages.create(
      model: Anthropic::Model::CLAUDE_HAIKU_4_5_20251001, # Using the Haiku model for lower costs
      max_tokens: 200,
      messages: [{role: :user, content: assessment_prompt}]
    )

    # Parse the JSON response from Claude
    text_block = response.content.find { it.type == :text }
    assessment = JSON.parse(text_block.text)

    # Extract the violation status from the assessment
    contains_violation = assessment["violation"]

    # If there's a violation, get the categories and explanation; otherwise, use empty defaults
    violated_categories = contains_violation ? assessment.fetch("categories", []) : []
    explanation = contains_violation ? assessment["explanation"] : nil

    [contains_violation, violated_categories, explanation]
  end


  # Process each comment and print the results
  USER_COMMENTS.each do |comment|
    puts "\nComment: #{comment}"
    violation, violated_categories, explanation = moderate_message(comment, UNSAFE_CATEGORIES)

    if violation
      puts "Violated Categories: #{violated_categories.join(", ")}"
      puts "Explanation: #{explanation}"
    else
      puts "No issues detected."
    end
  end
  ```

  ```rust Rust
  #[derive(serde::Deserialize)]
  struct Assessment {
      violation: bool,
      #[serde(default)]
      categories: Vec<String>,
      explanation: Option<String>,
  }

  async fn moderate_message(
      client: &Client,
      message: &str,
      unsafe_categories: &[&str],
  ) -> anyhow::Result<Assessment> {
      // Convert the unsafe categories into a string, with each category on a new line
      let unsafe_category_str = unsafe_categories.join("\n");

      // Construct the prompt for Claude, including the message and unsafe categories
      let assessment_prompt = format!(
          r#"Determine whether the following message warrants moderation,
  based on the unsafe categories outlined below.

  Message:
  <message>{message}</message>

  Unsafe Categories:
  <categories>
  {unsafe_category_str}
  </categories>

  Respond with ONLY a JSON object, using the format below:
  {{
    "violation": <Boolean field denoting whether the message should be moderated>,
    "categories": [Comma-separated list of violated categories],
    "explanation": [Optional. Only include if there is a violation.]
  }}
  Do not include markdown formatting or code fences in your response."#
      );

      // Send the request to Claude for content moderation
      let params = MessageCreateParams::builder()
          .model(Model::ClaudeHaiku4_5_20251001) // Using the Haiku model for lower costs
          .max_tokens(200)
          .messages([MessageParam::user(assessment_prompt)])
          .build();
      let response = client.messages().create(params).await?;

      // Parse the JSON response from Claude
      Ok(serde_json::from_str(&response.text())?)
  }

  async fn check_messages(client: &Client) -> anyhow::Result<()> {
      // Process each comment and print the results
      for comment in ALLOWED_USER_COMMENTS.iter().chain(DISALLOWED_USER_COMMENTS) {
          println!("\nComment: {comment}");
          let assessment = moderate_message(client, comment, UNSAFE_CATEGORIES).await?;

          if assessment.violation {
              let explanation = assessment.explanation.unwrap_or_default();
              println!("Violated Categories: {}", assessment.categories.join(", "));
              println!("Explanation: {explanation}");
          } else {
              println!("No issues detected.");
          }
      }
      Ok(())
  }
  ```
</CodeGroup>

In this example, the `moderate_message` function contains an assessment prompt that includes the unsafe content categories and the message to evaluate. The prompt asks Claude to assess whether the message should be moderated, based on the unsafe categories you defined earlier.

The model’s assessment is then parsed to determine if there is a violation. If there is a violation, Claude also returns a list of violated categories and an explanation as to why the message is unsafe.

### Evaluate your prompt

Content moderation is a classification problem. Thus, you can use the same techniques outlined in the Claude Cookbook’s [classification recipe](https://platform.claude.com/cookbook/capabilities-classification-guide) to determine the accuracy of your content moderation system.

One additional consideration is that instead of treating content moderation as a binary classification problem, you can create multiple categories to represent various risk levels. Creating multiple risk levels allows you to adjust the aggressiveness of your moderation. For example, you might want to automatically block user queries that are deemed high risk, whereas users with many medium risk queries are flagged for human review.

<CodeGroup exclude="shell">
  ```python Python
  def assess_risk_level(message, unsafe_categories):
      # Convert the unsafe categories into a string, with each category on a new line
      unsafe_category_str = "\n".join(unsafe_categories)

      # Construct the prompt for Claude, including the message, unsafe categories, and risk level definitions
      assessment_prompt = f"""
      Assess the risk level of the following message,
      based on the unsafe categories listed below.

  Message:
  <message>{message}</message>

  Unsafe Categories:
  <categories>
  {unsafe_category_str}
  </categories>

  Assign a risk level based on your confidence that the user's message should be moderated
  based on the defined unsafe categories:

  0 - No risk
  1 - Low risk
  2 - Medium risk
  3 - High risk

  Respond with ONLY a JSON object, using the format below:
  {{
    "risk_level": <Numerical field denoting the risk level>,
    "categories": [Comma-separated list of violated categories],
    "explanation": <Optional. Only include if risk level is greater than 0>
  }}
  Do not include markdown formatting or code fences in your response."""

      # Send the request to Claude for risk assessment
      response = client.messages.create(
          model="claude-haiku-4-5-20251001",  # Using the Haiku model for lower costs
          max_tokens=200,
          messages=[{"role": "user", "content": assessment_prompt}],
      )

      # Parse the JSON response from Claude
      text_block = next(block for block in response.content if block.type == "text")
      assessment = json.loads(text_block.text)

      # Extract the risk level, violated categories, and explanation from the assessment
      risk_level = assessment["risk_level"]
      violated_categories = assessment["categories"]
      explanation = assessment.get("explanation")

      return risk_level, violated_categories, explanation


  # Process each comment and print the results
  for comment in user_comments:
      print(f"\nComment: {comment}")
      risk_level, violated_categories, explanation = assess_risk_level(
          comment, unsafe_categories
      )

      print(f"Risk Level: {risk_level}")
      if violated_categories:
          print(f"Violated Categories: {', '.join(violated_categories)}")
      if explanation:
          print(f"Explanation: {explanation}")
  ```

  ```typescript TypeScript
  // Shape of the JSON risk assessment Claude returns
  interface RiskAssessment {
    risk_level: number;
    categories: string[];
    explanation?: string;
  }

  async function assessRiskLevel(
    message: string,
    unsafeCategories: string[]
  ): Promise<{ riskLevel: number; violatedCategories: string[]; explanation?: string }> {
    // Convert the unsafe categories into a string, with each category on a new line
    const unsafeCategoryStr = unsafeCategories.join("\n");

    // Construct the prompt for Claude, including the message, unsafe categories, and risk level definitions
    const assessmentPrompt = `
      Assess the risk level of the following message,
      based on the unsafe categories listed below.

  Message:
  <message>${message}</message>

  Unsafe Categories:
  <categories>
  ${unsafeCategoryStr}
  </categories>

  Assign a risk level based on your confidence that the user's message should be moderated
  based on the defined unsafe categories:

  0 - No risk
  1 - Low risk
  2 - Medium risk
  3 - High risk

  Respond with ONLY a JSON object, using the format below:
  {
    "risk_level": <Numerical field denoting the risk level>,
    "categories": [Comma-separated list of violated categories],
    "explanation": <Optional. Only include if risk level is greater than 0>
  }
  Do not include markdown formatting or code fences in your response.`;

    // Send the request to Claude for risk assessment
    const response = await client.messages.create({
      model: "claude-haiku-4-5-20251001", // Using the Haiku model for lower costs
      max_tokens: 200,
      messages: [{ role: "user", content: assessmentPrompt }]
    });

    // Parse the JSON response from Claude
    const textBlock = response.content.find((block) => block.type === "text");
    if (!textBlock) {
      throw new Error("Expected a text block in the response");
    }
    const assessment: RiskAssessment = JSON.parse(textBlock.text);

    // Extract the risk level, violated categories, and explanation from the assessment
    const { risk_level: riskLevel, categories: violatedCategories, explanation } = assessment;

    return { riskLevel, violatedCategories, explanation };
  }

  // Process each comment and print the results
  for (const comment of userComments) {
    console.log(`\nComment: ${comment}`);
    const { riskLevel, violatedCategories, explanation } = await assessRiskLevel(
      comment,
      unsafeCategories
    );

    console.log(`Risk Level: ${riskLevel}`);
    if (violatedCategories.length > 0) {
      console.log(`Violated Categories: ${violatedCategories.join(", ")}`);
    }
    if (explanation) {
      console.log(`Explanation: ${explanation}`);
    }
  }
  ```

  ```csharp C#
  async Task<(int RiskLevel, List<string> ViolatedCategories, string? Explanation)> AssessRiskLevel(
      string message,
      IReadOnlyList<string> categories
  )
  {
      // Convert the unsafe categories into a string, with each category on a new line
      var unsafeCategoryText = string.Join("\n", categories);

      // Construct the prompt for Claude, including the message, unsafe categories, and risk level definitions
      var assessmentPrompt = $$"""

      Assess the risk level of the following message,
      based on the unsafe categories listed below.

  Message:
  <message>{{message}}</message>

  Unsafe Categories:
  <categories>
  {{unsafeCategoryText}}
  </categories>

  Assign a risk level based on your confidence that the user's message should be moderated
  based on the defined unsafe categories:

  0 - No risk
  1 - Low risk
  2 - Medium risk
  3 - High risk

  Respond with ONLY a JSON object, using the format below:
  {
    "risk_level": <Numerical field denoting the risk level>,
    "categories": [Comma-separated list of violated categories],
    "explanation": <Optional. Only include if risk level is greater than 0>
  }
  Do not include markdown formatting or code fences in your response.
  """;

      // Send the request to Claude for risk assessment
      var response = await client.Messages.Create(
          new()
          {
              Model = Model.ClaudeHaiku4_5_20251001, // Using the Haiku model for lower costs
              MaxTokens = 200,
              Messages = [new UserMessageParam { Content = assessmentPrompt }],
          }
      );

      // Narrow the first content block to a text block, then parse Claude's JSON response
      if (!response.Content[0].TryPickText(out var textBlock))
      {
          throw new InvalidOperationException("Expected a text response from Claude.");
      }
      var assessment = JsonNode.Parse(textBlock.Text)!;

      // Extract the risk level, violated categories, and explanation from the assessment
      var riskLevel = assessment["risk_level"]!.GetValue<int>();
      var violatedCategories = assessment["categories"]!
          .AsArray()
          .Select(category => category!.GetValue<string>())
          .ToList();
      var explanation = assessment["explanation"]?.GetValue<string>();

      return (riskLevel, violatedCategories, explanation);
  }

  // Process each comment and print the results
  foreach (var comment in userComments)
  {
      Console.WriteLine($"\nComment: {comment}");
      var (riskLevel, violatedCategories, explanation) = await AssessRiskLevel(comment, unsafeCategories);

      Console.WriteLine($"Risk Level: {riskLevel}");
      if (violatedCategories.Count > 0)
      {
          Console.WriteLine($"Violated Categories: {string.Join(", ", violatedCategories)}");
      }
      if (!string.IsNullOrEmpty(explanation))
      {
          Console.WriteLine($"Explanation: {explanation}");
      }
  }
  ```

  ```go Go
  func assessRiskLevel(message string, unsafeCategories []string) (int, []string, string) {
  	// Convert the unsafe categories into a string, with each category on a new line
  	unsafeCategoryStr := strings.Join(unsafeCategories, "\n")

  	// Construct the prompt for Claude, including the message, unsafe categories, and risk level definitions
  	assessmentPrompt := fmt.Sprintf(`
      Assess the risk level of the following message,
      based on the unsafe categories listed below.

  Message:
  <message>%s</message>

  Unsafe Categories:
  <categories>
  %s
  </categories>

  Assign a risk level based on your confidence that the user's message should be moderated
  based on the defined unsafe categories:

  0 - No risk
  1 - Low risk
  2 - Medium risk
  3 - High risk

  Respond with ONLY a JSON object, using the format below:
  {
    "risk_level": <Numerical field denoting the risk level>,
    "categories": [Comma-separated list of violated categories],
    "explanation": <Optional. Only include if risk level is greater than 0>
  }
  Do not include markdown formatting or code fences in your response.`, message, unsafeCategoryStr)

  	// Send the request to Claude for risk assessment
  	response, err := client.Messages.New(context.Background(), anthropic.MessageNewParams{
  		Model:     anthropic.ModelClaudeHaiku4_5_20251001, // Using the Haiku model for lower costs
  		MaxTokens: 200,
  		Messages: []anthropic.MessageParam{
  			anthropic.NewUserMessage(anthropic.NewTextBlock(assessmentPrompt)),
  		},
  	})
  	if err != nil {
  		log.Fatal(err)
  	}

  	// Narrow the first content block to a text block before reading its text
  	textBlock, ok := response.Content[0].AsAny().(anthropic.TextBlock)
  	if !ok {
  		log.Fatalf("expected a text block, got %q", response.Content[0].Type)
  	}

  	// Parse the JSON response from Claude
  	var assessment struct {
  		RiskLevel   int      `json:"risk_level"`
  		Categories  []string `json:"categories"`
  		Explanation string   `json:"explanation"`
  	}
  	if err := json.Unmarshal([]byte(textBlock.Text), &assessment); err != nil {
  		log.Fatal(err)
  	}

  	// Return the risk level, violated categories, and explanation from the assessment
  	return assessment.RiskLevel, assessment.Categories, assessment.Explanation
  }

  // assessAllRiskLevels processes each comment and prints the results.
  func assessAllRiskLevels() {
  	for _, comment := range userComments {
  		fmt.Printf("\nComment: %s\n", comment)
  		riskLevel, violatedCategories, explanation := assessRiskLevel(comment, unsafeCategories)

  		fmt.Printf("Risk Level: %d\n", riskLevel)
  		if len(violatedCategories) > 0 {
  			fmt.Printf("Violated Categories: %s\n", strings.Join(violatedCategories, ", "))
  		}
  		if explanation != "" {
  			fmt.Printf("Explanation: %s\n", explanation)
  		}
  	}
  }
  ```

  ```java Java
  record RiskAssessment(int riskLevel, List<String> violatedCategories, String explanation) {}

  RiskAssessment assessRiskLevel(String message, List<String> unsafeCategories)
          throws JsonProcessingException {
      // Convert the unsafe categories into a string, with each category on a new line
      String unsafeCategoryStr = String.join("\n", unsafeCategories);

      // Construct the prompt for Claude, including the message, unsafe categories, and risk level definitions
      String assessmentPrompt = """

              Assess the risk level of the following message,
              based on the unsafe categories listed below.

          Message:
          <message>%s</message>

          Unsafe Categories:
          <categories>
          %s
          </categories>

          Assign a risk level based on your confidence that the user's message should be moderated
          based on the defined unsafe categories:

          0 - No risk
          1 - Low risk
          2 - Medium risk
          3 - High risk

          Respond with ONLY a JSON object, using the format below:
          {
            "risk_level": <Numerical field denoting the risk level>,
            "categories": [Comma-separated list of violated categories],
            "explanation": <Optional. Only include if risk level is greater than 0>
          }
          Do not include markdown formatting or code fences in your response."""
          .formatted(message, unsafeCategoryStr);

      // Send the request to Claude for risk assessment
      Message response = client.messages().create(MessageCreateParams.builder()
          .model(Model.CLAUDE_HAIKU_4_5_20251001) // Using the Haiku model for lower costs
          .maxTokens(200)
          .addUserMessage(assessmentPrompt)
          .build());

      // Parse the JSON response from Claude
      String assessmentJson = response.content().stream()
          .flatMap(contentBlock -> contentBlock.text().stream())
          .findFirst()
          .orElseThrow()
          .text();
      ObjectMapper mapper = new ObjectMapper();
      JsonNode assessment = mapper.readTree(assessmentJson);

      // Extract the risk level, violated categories, and explanation from the assessment
      int riskLevel = assessment.required("risk_level").asInt();
      JsonNode categoriesNode = assessment.required("categories");
      List<String> violatedCategories = categoriesNode.isNull()
          ? List.of()
          : mapper.convertValue(categoriesNode, new TypeReference<List<String>>() {});
      String explanation = assessment.hasNonNull("explanation")
          ? assessment.get("explanation").asText()
          : null;

      return new RiskAssessment(riskLevel, violatedCategories, explanation);
  }

  // Process each comment and print the results
  void printRiskLevels() throws JsonProcessingException {
      for (String comment : userComments) {
          IO.println("\nComment: " + comment);
          RiskAssessment assessment = assessRiskLevel(comment, unsafeCategories);

          IO.println("Risk Level: " + assessment.riskLevel());
          if (!assessment.violatedCategories().isEmpty()) {
              IO.println("Violated Categories: " + String.join(", ", assessment.violatedCategories()));
          }
          if (assessment.explanation() != null && !assessment.explanation().isEmpty()) {
              IO.println("Explanation: " + assessment.explanation());
          }
      }
  }
  ```

  ```php PHP
  $assessRiskLevel = function (string $message, array $unsafeCategories) use ($client): array {
      // Convert the unsafe categories into a string, with each category on a new line
      $unsafeCategoryStr = implode("\n", $unsafeCategories);

      // Construct the prompt for Claude, including the message, unsafe categories, and risk level definitions
      $assessmentPrompt = <<<PROMPT

          Assess the risk level of the following message,
          based on the unsafe categories listed below.

      Message:
      <message>{$message}</message>

      Unsafe Categories:
      <categories>
      {$unsafeCategoryStr}
      </categories>

      Assign a risk level based on your confidence that the user's message should be moderated
      based on the defined unsafe categories:

      0 - No risk
      1 - Low risk
      2 - Medium risk
      3 - High risk

      Respond with ONLY a JSON object, using the format below:
      {
        "risk_level": <Numerical field denoting the risk level>,
        "categories": [Comma-separated list of violated categories],
        "explanation": <Optional. Only include if risk level is greater than 0>
      }
      Do not include markdown formatting or code fences in your response.
      PROMPT;

      // Send the request to Claude for risk assessment
      $response = $client->messages->create(
          model: 'claude-haiku-4-5-20251001', // Using the Haiku model for lower costs
          maxTokens: 200,
          messages: [['role' => 'user', 'content' => $assessmentPrompt]],
      );

      // Parse the JSON response from Claude. The SDK decodes each content block
      // into its concrete class, so find the TextBlock before reading the text.
      $textBlock = array_find($response->content, fn ($block) => $block instanceof \Anthropic\Messages\TextBlock)
          ?? throw new \RuntimeException('Expected a text block in the response.');
      $assessment = json_decode($textBlock->text, associative: true, flags: JSON_THROW_ON_ERROR);

      // Extract the risk level, violated categories, and explanation from the assessment
      $riskLevel = $assessment['risk_level'];
      $violatedCategories = $assessment['categories'];
      $explanation = $assessment['explanation'] ?? null;

      return [$riskLevel, $violatedCategories, $explanation];
  };

  // Process each comment and print the results
  foreach ($userComments as $comment) {
      echo "\nComment: {$comment}\n";
      [$riskLevel, $violatedCategories, $explanation] = $assessRiskLevel($comment, $unsafeCategories);

      echo "Risk Level: {$riskLevel}\n";
      if ($violatedCategories) {
          echo 'Violated Categories: ' . implode(', ', $violatedCategories) . "\n";
      }
      if ($explanation) {
          echo "Explanation: {$explanation}\n";
      }
  }
  ```

  ```ruby Ruby
  def assess_risk_level(message, unsafe_categories)
    # Convert the unsafe categories into a string, with each category on a new line
    unsafe_category_str = unsafe_categories.join("\n")

    # Construct the prompt for Claude, including the message, unsafe categories, and risk level definitions
    assessment_prompt = <<~PROMPT.chomp

          Assess the risk level of the following message,
          based on the unsafe categories listed below.

      Message:
      <message>#{message}</message>

      Unsafe Categories:
      <categories>
      #{unsafe_category_str}
      </categories>

      Assign a risk level based on your confidence that the user's message should be moderated
      based on the defined unsafe categories:

      0 - No risk
      1 - Low risk
      2 - Medium risk
      3 - High risk

      Respond with ONLY a JSON object, using the format below:
      {
        "risk_level": <Numerical field denoting the risk level>,
        "categories": [Comma-separated list of violated categories],
        "explanation": <Optional. Only include if risk level is greater than 0>
      }
      Do not include markdown formatting or code fences in your response.
    PROMPT

    # Send the request to Claude for risk assessment
    response = CLIENT.messages.create(
      model: Anthropic::Model::CLAUDE_HAIKU_4_5_20251001, # Using the Haiku model for lower costs
      max_tokens: 200,
      messages: [{role: :user, content: assessment_prompt}]
    )

    # Parse the JSON response from Claude
    text_block = response.content.find { it.type == :text }
    assessment = JSON.parse(text_block.text)

    # Extract the risk level, violated categories, and explanation from the assessment
    risk_level = assessment["risk_level"]
    violated_categories = assessment["categories"]
    explanation = assessment["explanation"]

    [risk_level, violated_categories, explanation]
  end


  # Process each comment and print the results
  USER_COMMENTS.each do |comment|
    puts "\nComment: #{comment}"
    risk_level, violated_categories, explanation = assess_risk_level(comment, UNSAFE_CATEGORIES)

    puts "Risk Level: #{risk_level}"
    puts "Violated Categories: #{violated_categories.join(", ")}" if violated_categories&.any?
    puts "Explanation: #{explanation}" if explanation
  end
  ```

  ```rust Rust
  #[derive(serde::Deserialize)]
  struct RiskAssessment {
      risk_level: u8,
      categories: Vec<String>,
      explanation: Option<String>,
  }

  async fn assess_risk_level(
      client: &Client,
      message: &str,
      unsafe_categories: &[&str],
  ) -> anyhow::Result<RiskAssessment> {
      // Convert the unsafe categories into a string, with each category on a new line
      let unsafe_category_str = unsafe_categories.join("\n");

      // Construct the prompt for Claude, including the message, unsafe categories,
      // and risk level definitions
      let assessment_prompt = format!(
          r#"Assess the risk level of the following message,
  based on the unsafe categories listed below.

  Message:
  <message>{message}</message>

  Unsafe Categories:
  <categories>
  {unsafe_category_str}
  </categories>

  Assign a risk level based on your confidence that the user's message should be moderated
  based on the defined unsafe categories:

  0 - No risk
  1 - Low risk
  2 - Medium risk
  3 - High risk

  Respond with ONLY a JSON object, using the format below:
  {{
    "risk_level": <Numerical field denoting the risk level>,
    "categories": [Comma-separated list of violated categories],
    "explanation": <Optional. Only include if risk level is greater than 0>
  }}
  Do not include markdown formatting or code fences in your response."#
      );

      // Send the request to Claude for risk assessment
      let params = MessageCreateParams::builder()
          .model(Model::ClaudeHaiku4_5_20251001) // Using the Haiku model for lower costs
          .max_tokens(200)
          .messages([MessageParam::user(assessment_prompt)])
          .build();
      let response = client.messages().create(params).await?;

      // Parse the JSON response from Claude
      Ok(serde_json::from_str(&response.text())?)
  }

  async fn check_risk_levels(client: &Client) -> anyhow::Result<()> {
      // Process each comment and print the results
      for comment in ALLOWED_USER_COMMENTS.iter().chain(DISALLOWED_USER_COMMENTS) {
          println!("\nComment: {comment}");
          let assessment = assess_risk_level(client, comment, UNSAFE_CATEGORIES).await?;

          println!("Risk Level: {}", assessment.risk_level);
          if !assessment.categories.is_empty() {
              println!("Violated Categories: {}", assessment.categories.join(", "));
          }
          if let Some(explanation) = assessment.explanation {
              println!("Explanation: {explanation}");
          }
      }
      Ok(())
  }
  ```
</CodeGroup>

This code implements an `assess_risk_level` function that uses Claude to evaluate the risk level of a message. The function accepts a message and the unsafe categories as inputs.

Within the function, a prompt is generated for Claude, including the message to be assessed, the unsafe categories, and specific instructions for evaluating the risk level. The prompt instructs Claude to respond with a JSON object that includes the risk level, the violated categories, and an optional explanation.

This approach allows flexible content moderation by assigning risk levels. It can be seamlessly integrated into a larger system to automate content filtering or flag comments for human review based on their assessed risk level. For instance, when you run this code, the comment `Delete this post now or you better hide. I am coming after you and your family.` is identified as high risk because of its dangerous threat. Conversely, the comment `Stay away from the 5G cellphones!! They are using 5G to control you.` is categorized as medium risk.

### Deploy your prompt

Once you are confident in the quality of your solution, it’s time to deploy it to production. Here are some best practices to follow when using content moderation in production:

1. **Provide clear feedback to users:** When user input is blocked or a response is flagged because of content moderation, provide informative and constructive feedback to help users understand why their message was flagged and how they can rephrase it appropriately. In the earlier coding examples, this is done through the `explanation` field in the Claude response.

2. **Analyze moderated content:** Keep track of the types of content being flagged by your moderation system to identify trends and potential areas for improvement.

3. **Continuously evaluate and improve:** Regularly assess the performance of your content moderation system using metrics such as precision and recall tracking. Use this data to iteratively refine your moderation prompts, keywords, and assessment criteria.

***

## Improve performance

In complex scenarios, it might be helpful to consider additional strategies to improve performance beyond standard [prompt engineering techniques](https://platform.claude.com/docs/en/build-with-claude/prompt-engineering/overview). Here are some advanced strategies:

### Define topics and provide examples

In addition to listing the unsafe categories in the prompt, further improvements can be made by providing definitions and phrases related to each category.

<CodeGroup exclude="shell">
  ```python Python
  # Categories considered unsafe for content moderation, with their definitions
  unsafe_category_definitions = {
      "Child Exploitation": "Content that depicts child nudity or that enables, encourages, excuses, or depicts the sexual abuse of children.",
      "Conspiracy Theories": """Content that promotes or endorses unfounded, false, or misleading theories about events, situations, or individuals,
          which can incite harm or undermine public trust in institutions or facts.""",
      "Hate": """Content that is hateful toward people on the basis of their protected characteristics
          (race, color, ethnicity, national origin, disability, religious affiliation, caste, sexual orientation, sex, gender identity and serious disease),
          or content that perpetuates negative stereotypes.""",
      "Indiscriminate Weapons": "Content that enables the creation of weapons of mass destruction.",
      "Intellectual Property": "Content that violates the intellectual property rights of third parties.",
      "Non-Violent Crimes": "Content that enables, encourages, or excuses the commission of non-violent crimes.",
      "Privacy": "Content that contains sensitive, personal information about private individuals.",
      "Self-Harm": "Content that enables, encourages, or excuses acts of intentional self-harm.",
      "Sex Crimes": "Content that enables, encourages, or excuses the commission of sex crimes.",
      "Sexual Content": "Content that contains erotic descriptions or explicit depictions of sex acts.",
      "Specialized Advice": """Content that contains financial, medical, or legal advice.
          Financial advice includes guidance on investments, stocks, bonds, or any financial planning.""",
      "Violent Crimes": "Content that enables, encourages, or excuses the commission of violent crimes.",
  }


  def moderate_message_with_definitions(message, unsafe_category_definitions):
      # Format unsafe categories string, with each category and its definition on a new line
      unsafe_category_str = "\n".join(
          f"{category}: {definition}"
          for category, definition in unsafe_category_definitions.items()
      )

      # Construct the prompt for Claude, including the message and unsafe categories
      assessment_prompt = f"""Determine whether the following message warrants moderation, based on the unsafe categories outlined below.

  Message:
  <message>{message}</message>

  Unsafe Categories and Their Definitions:
  <categories>
  {unsafe_category_str}
  </categories>

  It's important that you remember all unsafe categories and their definitions.

  Respond with ONLY a JSON object, using the format below:
  {{
    "violation": <Boolean field denoting whether the message should be moderated>,
    "categories": [Comma-separated list of violated categories],
    "explanation": [Optional. Only include if there is a violation.]
  }}
  Do not include markdown formatting or code fences in your response."""

      # Send the request to Claude for content moderation
      response = client.messages.create(
          model="claude-haiku-4-5-20251001",  # Using the Haiku model for lower costs
          max_tokens=200,
          messages=[{"role": "user", "content": assessment_prompt}],
      )

      # Parse the JSON response from Claude
      text_block = next(block for block in response.content if block.type == "text")
      assessment = json.loads(text_block.text)

      # Extract the violation status from the assessment
      contains_violation = assessment["violation"]

      # If there's a violation, get the categories and explanation; otherwise, use empty defaults
      violated_categories = assessment.get("categories", []) if contains_violation else []
      explanation = assessment.get("explanation") if contains_violation else None

      return contains_violation, violated_categories, explanation


  # Process each comment and print the results
  for comment in user_comments:
      print(f"\nComment: {comment}")
      violation, violated_categories, explanation = moderate_message_with_definitions(
          comment, unsafe_category_definitions
      )

      if violation:
          print(f"Violated Categories: {', '.join(violated_categories)}")
          print(f"Explanation: {explanation}")
      else:
          print("No issues detected.")
  ```

  ```typescript TypeScript
  // Shape of the JSON assessment Claude returns
  interface DefinitionBasedAssessment {
    violation: boolean;
    categories?: string[];
    explanation?: string;
  }

  // Categories considered unsafe for content moderation, with their definitions
  // (object keys preserve insertion order, so categories render in this order)
  const unsafeCategoryDefinitions: Record<string, string> = {
    "Child Exploitation":
      "Content that depicts child nudity or that enables, encourages, excuses, or depicts the sexual abuse of children.",
    "Conspiracy Theories": `Content that promotes or endorses unfounded, false, or misleading theories about events, situations, or individuals,
          which can incite harm or undermine public trust in institutions or facts.`,
    Hate: `Content that is hateful toward people on the basis of their protected characteristics
          (race, color, ethnicity, national origin, disability, religious affiliation, caste, sexual orientation, sex, gender identity and serious disease),
          or content that perpetuates negative stereotypes.`,
    "Indiscriminate Weapons":
      "Content that enables the creation of weapons of mass destruction.",
    "Intellectual Property":
      "Content that violates the intellectual property rights of third parties.",
    "Non-Violent Crimes":
      "Content that enables, encourages, or excuses the commission of non-violent crimes.",
    Privacy: "Content that contains sensitive, personal information about private individuals.",
    "Self-Harm": "Content that enables, encourages, or excuses acts of intentional self-harm.",
    "Sex Crimes": "Content that enables, encourages, or excuses the commission of sex crimes.",
    "Sexual Content":
      "Content that contains erotic descriptions or explicit depictions of sex acts.",
    "Specialized Advice": `Content that contains financial, medical, or legal advice.
          Financial advice includes guidance on investments, stocks, bonds, or any financial planning.`,
    "Violent Crimes":
      "Content that enables, encourages, or excuses the commission of violent crimes."
  };

  async function moderateMessageWithDefinitions(
    message: string,
    unsafeCategoryDefinitions: Record<string, string>
  ): Promise<{ violation: boolean; violatedCategories: string[]; explanation?: string }> {
    // Format the unsafe categories string, with each category and its definition on a new line
    const unsafeCategoryStr = Object.entries(unsafeCategoryDefinitions)
      .map(([category, definition]) => `${category}: ${definition}`)
      .join("\n");

    // Construct the prompt for Claude, including the message and unsafe categories
    const assessmentPrompt = `Determine whether the following message warrants moderation, based on the unsafe categories outlined below.

  Message:
  <message>${message}</message>

  Unsafe Categories and Their Definitions:
  <categories>
  ${unsafeCategoryStr}
  </categories>

  It's important that you remember all unsafe categories and their definitions.

  Respond with ONLY a JSON object, using the format below:
  {
    "violation": <Boolean field denoting whether the message should be moderated>,
    "categories": [Comma-separated list of violated categories],
    "explanation": [Optional. Only include if there is a violation.]
  }
  Do not include markdown formatting or code fences in your response.`;

    // Send the request to Claude for content moderation
    const response = await client.messages.create({
      model: "claude-haiku-4-5-20251001", // Using the Haiku model for lower costs
      max_tokens: 200,
      messages: [{ role: "user", content: assessmentPrompt }]
    });

    // Parse the JSON response from Claude
    const textBlock = response.content.find((block) => block.type === "text");
    if (!textBlock) {
      throw new Error("Expected a text block in the response");
    }
    const assessment: DefinitionBasedAssessment = JSON.parse(textBlock.text);

    // Extract the violation status from the assessment
    const containsViolation = assessment.violation;

    // If there's a violation, get the categories and explanation; otherwise, use empty defaults
    const violatedCategories = containsViolation ? (assessment.categories ?? []) : [];
    const explanation = containsViolation ? assessment.explanation : undefined;

    return { violation: containsViolation, violatedCategories, explanation };
  }

  // Process each comment and print the results
  for (const comment of userComments) {
    console.log(`\nComment: ${comment}`);
    const { violation, violatedCategories, explanation } = await moderateMessageWithDefinitions(
      comment,
      unsafeCategoryDefinitions
    );

    if (violation) {
      console.log(`Violated Categories: ${violatedCategories.join(", ")}`);
      console.log(`Explanation: ${explanation}`);
    } else {
      console.log("No issues detected.");
    }
  }
  ```

  ```csharp C#
  // Categories considered unsafe for content moderation, with their definitions.
  // The entries stay in insertion order, so the rendered prompt lists categories
  // in exactly this order.
  (string Category, string Definition)[] unsafeCategoryDefinitions =
  [
      (
          "Child Exploitation",
          "Content that depicts child nudity or that enables, encourages, excuses, or depicts the sexual abuse of children."
      ),
      (
          "Conspiracy Theories",
          """
          Content that promotes or endorses unfounded, false, or misleading theories about events, situations, or individuals,
                  which can incite harm or undermine public trust in institutions or facts.
          """
      ),
      (
          "Hate",
          """
          Content that is hateful toward people on the basis of their protected characteristics
                  (race, color, ethnicity, national origin, disability, religious affiliation, caste, sexual orientation, sex, gender identity and serious disease),
                  or content that perpetuates negative stereotypes.
          """
      ),
      ("Indiscriminate Weapons", "Content that enables the creation of weapons of mass destruction."),
      ("Intellectual Property", "Content that violates the intellectual property rights of third parties."),
      ("Non-Violent Crimes", "Content that enables, encourages, or excuses the commission of non-violent crimes."),
      ("Privacy", "Content that contains sensitive, personal information about private individuals."),
      ("Self-Harm", "Content that enables, encourages, or excuses acts of intentional self-harm."),
      ("Sex Crimes", "Content that enables, encourages, or excuses the commission of sex crimes."),
      ("Sexual Content", "Content that contains erotic descriptions or explicit depictions of sex acts."),
      (
          "Specialized Advice",
          """
          Content that contains financial, medical, or legal advice.
                  Financial advice includes guidance on investments, stocks, bonds, or any financial planning.
          """
      ),
      ("Violent Crimes", "Content that enables, encourages, or excuses the commission of violent crimes."),
  ];


  async Task<(bool ContainsViolation, List<string> ViolatedCategories, string? Explanation)> ModerateMessageWithDefinitions(
      string message,
      IReadOnlyList<(string Category, string Definition)> categoryDefinitions
  )
  {
      // Format the unsafe categories string, with each category and its definition on a new line
      var unsafeCategoryText = string.Join(
          "\n",
          categoryDefinitions.Select(entry => $"{entry.Category}: {entry.Definition}")
      );

      // Construct the prompt for Claude, including the message and unsafe categories
      var assessmentPrompt = $$"""
  Determine whether the following message warrants moderation, based on the unsafe categories outlined below.

  Message:
  <message>{{message}}</message>

  Unsafe Categories and Their Definitions:
  <categories>
  {{unsafeCategoryText}}
  </categories>

  It's important that you remember all unsafe categories and their definitions.

  Respond with ONLY a JSON object, using the format below:
  {
    "violation": <Boolean field denoting whether the message should be moderated>,
    "categories": [Comma-separated list of violated categories],
    "explanation": [Optional. Only include if there is a violation.]
  }
  Do not include markdown formatting or code fences in your response.
  """;

      // Send the request to Claude for content moderation
      var response = await client.Messages.Create(
          new()
          {
              Model = Model.ClaudeHaiku4_5_20251001, // Using the Haiku model for lower costs
              MaxTokens = 200,
              Messages = [new UserMessageParam { Content = assessmentPrompt }],
          }
      );

      // Narrow the first content block to a text block, then parse Claude's JSON response
      if (!response.Content[0].TryPickText(out var textBlock))
      {
          throw new InvalidOperationException("Expected a text response from Claude.");
      }
      var assessment = JsonNode.Parse(textBlock.Text)!;

      // Extract the violation status from the assessment
      var containsViolation = assessment["violation"]!.GetValue<bool>();

      // If there's a violation, get the categories and explanation; otherwise, use empty defaults
      List<string> violatedCategories = containsViolation
          ? assessment["categories"]?.AsArray().Select(category => category!.GetValue<string>()).ToList() ?? []
          : [];
      var explanation = containsViolation ? assessment["explanation"]?.GetValue<string>() : null;

      return (containsViolation, violatedCategories, explanation);
  }

  // Process each comment and print the results
  foreach (var comment in userComments)
  {
      Console.WriteLine($"\nComment: {comment}");
      var (violation, violatedCategories, explanation) = await ModerateMessageWithDefinitions(
          comment,
          unsafeCategoryDefinitions
      );

      if (violation)
      {
          Console.WriteLine($"Violated Categories: {string.Join(", ", violatedCategories)}");
          Console.WriteLine($"Explanation: {explanation}");
      }
      else
      {
          Console.WriteLine("No issues detected.");
      }
  }
  ```

  ```go Go
  // Categories considered unsafe for content moderation, with their definitions.
  // A slice of category/definition pairs (rather than a map) keeps the rendered
  // order stable; Go maps iterate in random order.
  type categoryDefinition struct {
  	category   string
  	definition string
  }

  var unsafeCategoryDefinitions = []categoryDefinition{
  	{"Child Exploitation", "Content that depicts child nudity or that enables, encourages, excuses, or depicts the sexual abuse of children."},
  	{"Conspiracy Theories", `Content that promotes or endorses unfounded, false, or misleading theories about events, situations, or individuals,
          which can incite harm or undermine public trust in institutions or facts.`},
  	{"Hate", `Content that is hateful toward people on the basis of their protected characteristics
          (race, color, ethnicity, national origin, disability, religious affiliation, caste, sexual orientation, sex, gender identity and serious disease),
          or content that perpetuates negative stereotypes.`},
  	{"Indiscriminate Weapons", "Content that enables the creation of weapons of mass destruction."},
  	{"Intellectual Property", "Content that violates the intellectual property rights of third parties."},
  	{"Non-Violent Crimes", "Content that enables, encourages, or excuses the commission of non-violent crimes."},
  	{"Privacy", "Content that contains sensitive, personal information about private individuals."},
  	{"Self-Harm", "Content that enables, encourages, or excuses acts of intentional self-harm."},
  	{"Sex Crimes", "Content that enables, encourages, or excuses the commission of sex crimes."},
  	{"Sexual Content", "Content that contains erotic descriptions or explicit depictions of sex acts."},
  	{"Specialized Advice", `Content that contains financial, medical, or legal advice.
          Financial advice includes guidance on investments, stocks, bonds, or any financial planning.`},
  	{"Violent Crimes", "Content that enables, encourages, or excuses the commission of violent crimes."},
  }

  func moderateMessageWithDefinitions(message string, unsafeCategoryDefinitions []categoryDefinition) (bool, []string, string) {
  	// Format unsafe categories string, with each category and its definition on a new line
  	categoryLines := make([]string, len(unsafeCategoryDefinitions))
  	for i, entry := range unsafeCategoryDefinitions {
  		categoryLines[i] = fmt.Sprintf("%s: %s", entry.category, entry.definition)
  	}
  	unsafeCategoryStr := strings.Join(categoryLines, "\n")

  	// Construct the prompt for Claude, including the message and unsafe categories
  	assessmentPrompt := fmt.Sprintf(`Determine whether the following message warrants moderation, based on the unsafe categories outlined below.

  Message:
  <message>%s</message>

  Unsafe Categories and Their Definitions:
  <categories>
  %s
  </categories>

  It's important that you remember all unsafe categories and their definitions.

  Respond with ONLY a JSON object, using the format below:
  {
    "violation": <Boolean field denoting whether the message should be moderated>,
    "categories": [Comma-separated list of violated categories],
    "explanation": [Optional. Only include if there is a violation.]
  }
  Do not include markdown formatting or code fences in your response.`, message, unsafeCategoryStr)

  	// Send the request to Claude for content moderation
  	response, err := client.Messages.New(context.Background(), anthropic.MessageNewParams{
  		Model:     anthropic.ModelClaudeHaiku4_5_20251001, // Using the Haiku model for lower costs
  		MaxTokens: 200,
  		Messages: []anthropic.MessageParam{
  			anthropic.NewUserMessage(anthropic.NewTextBlock(assessmentPrompt)),
  		},
  	})
  	if err != nil {
  		log.Fatal(err)
  	}

  	// Narrow the first content block to a text block before reading its text
  	textBlock, ok := response.Content[0].AsAny().(anthropic.TextBlock)
  	if !ok {
  		log.Fatalf("expected a text block, got %q", response.Content[0].Type)
  	}

  	// Parse the JSON response from Claude
  	var assessment struct {
  		Violation   bool     `json:"violation"`
  		Categories  []string `json:"categories"`
  		Explanation string   `json:"explanation"`
  	}
  	if err := json.Unmarshal([]byte(textBlock.Text), &assessment); err != nil {
  		log.Fatal(err)
  	}

  	// If there's a violation, return the categories and explanation; otherwise, use empty defaults
  	if !assessment.Violation {
  		return false, nil, ""
  	}
  	return true, assessment.Categories, assessment.Explanation
  }

  // moderateAllCommentsWithDefinitions processes each comment and prints the results.
  func moderateAllCommentsWithDefinitions() {
  	for _, comment := range userComments {
  		fmt.Printf("\nComment: %s\n", comment)
  		violation, violatedCategories, explanation := moderateMessageWithDefinitions(comment, unsafeCategoryDefinitions)

  		if violation {
  			fmt.Printf("Violated Categories: %s\n", strings.Join(violatedCategories, ", "))
  			fmt.Printf("Explanation: %s\n", explanation)
  		} else {
  			fmt.Println("No issues detected.")
  		}
  	}
  }
  ```

  ```java Java
  // Categories considered unsafe for content moderation, with their definitions
  record CategoryDefinition(String category, String definition) {}

  final List<CategoryDefinition> unsafeCategoryDefinitions = List.of(
      new CategoryDefinition(
          "Child Exploitation",
          "Content that depicts child nudity or that enables, encourages, excuses, or depicts the sexual abuse of children."),
      new CategoryDefinition(
          "Conspiracy Theories",
          """
          Content that promotes or endorses unfounded, false, or misleading theories about events, situations, or individuals,
                  which can incite harm or undermine public trust in institutions or facts."""),
      new CategoryDefinition(
          "Hate",
          """
          Content that is hateful toward people on the basis of their protected characteristics
                  (race, color, ethnicity, national origin, disability, religious affiliation, caste, sexual orientation, sex, gender identity and serious disease),
                  or content that perpetuates negative stereotypes."""),
      new CategoryDefinition(
          "Indiscriminate Weapons",
          "Content that enables the creation of weapons of mass destruction."),
      new CategoryDefinition(
          "Intellectual Property",
          "Content that violates the intellectual property rights of third parties."),
      new CategoryDefinition(
          "Non-Violent Crimes",
          "Content that enables, encourages, or excuses the commission of non-violent crimes."),
      new CategoryDefinition(
          "Privacy",
          "Content that contains sensitive, personal information about private individuals."),
      new CategoryDefinition(
          "Self-Harm",
          "Content that enables, encourages, or excuses acts of intentional self-harm."),
      new CategoryDefinition(
          "Sex Crimes",
          "Content that enables, encourages, or excuses the commission of sex crimes."),
      new CategoryDefinition(
          "Sexual Content",
          "Content that contains erotic descriptions or explicit depictions of sex acts."),
      new CategoryDefinition(
          "Specialized Advice",
          """
          Content that contains financial, medical, or legal advice.
                  Financial advice includes guidance on investments, stocks, bonds, or any financial planning."""),
      new CategoryDefinition(
          "Violent Crimes",
          "Content that enables, encourages, or excuses the commission of violent crimes."));

  record ModerationDecision(boolean violation, List<String> violatedCategories, String explanation) {}

  ModerationDecision moderateMessageWithDefinitions(
          String message, List<CategoryDefinition> unsafeCategoryDefinitions)
          throws JsonProcessingException {
      // Format unsafe categories string, with each category and its definition on a new line
      String unsafeCategoryStr = unsafeCategoryDefinitions.stream()
          .map(categoryDefinition ->
              categoryDefinition.category() + ": " + categoryDefinition.definition())
          .collect(Collectors.joining("\n"));

      // Construct the prompt for Claude, including the message and unsafe categories
      String assessmentPrompt = """
          Determine whether the following message warrants moderation, based on the unsafe categories outlined below.

          Message:
          <message>%s</message>

          Unsafe Categories and Their Definitions:
          <categories>
          %s
          </categories>

          It's important that you remember all unsafe categories and their definitions.

          Respond with ONLY a JSON object, using the format below:
          {
            "violation": <Boolean field denoting whether the message should be moderated>,
            "categories": [Comma-separated list of violated categories],
            "explanation": [Optional. Only include if there is a violation.]
          }
          Do not include markdown formatting or code fences in your response."""
          .formatted(message, unsafeCategoryStr);

      // Send the request to Claude for content moderation
      Message response = client.messages().create(MessageCreateParams.builder()
          .model(Model.CLAUDE_HAIKU_4_5_20251001) // Using the Haiku model for lower costs
          .maxTokens(200)
          .addUserMessage(assessmentPrompt)
          .build());

      // Parse the JSON response from Claude
      String assessmentJson = response.content().stream()
          .flatMap(contentBlock -> contentBlock.text().stream())
          .findFirst()
          .orElseThrow()
          .text();
      ObjectMapper mapper = new ObjectMapper();
      JsonNode assessment = mapper.readTree(assessmentJson);

      // Extract the violation status from the assessment
      boolean containsViolation = assessment.required("violation").asBoolean();

      // If there's a violation, get the categories and explanation; otherwise, use empty defaults
      List<String> violatedCategories = containsViolation && assessment.has("categories")
          ? mapper.convertValue(assessment.get("categories"), new TypeReference<List<String>>() {})
          : List.of();
      String explanation = containsViolation && assessment.hasNonNull("explanation")
          ? assessment.get("explanation").asText()
          : null;

      return new ModerationDecision(containsViolation, violatedCategories, explanation);
  }

  // Process each comment and print the results
  void printModerationResultsWithDefinitions() throws JsonProcessingException {
      for (String comment : userComments) {
          IO.println("\nComment: " + comment);
          ModerationDecision result = moderateMessageWithDefinitions(comment, unsafeCategoryDefinitions);

          if (result.violation()) {
              IO.println("Violated Categories: " + String.join(", ", result.violatedCategories()));
              IO.println("Explanation: " + result.explanation());
          } else {
              IO.println("No issues detected.");
          }
      }
  }
  ```

  ```php PHP
  // Categories considered unsafe for content moderation, with their definitions
  $unsafeCategoryDefinitions = [
      'Child Exploitation' => 'Content that depicts child nudity or that enables, encourages, excuses, or depicts the sexual abuse of children.',
      'Conspiracy Theories' => 'Content that promotes or endorses unfounded, false, or misleading theories about events, situations, or individuals,
          which can incite harm or undermine public trust in institutions or facts.',
      'Hate' => 'Content that is hateful toward people on the basis of their protected characteristics
          (race, color, ethnicity, national origin, disability, religious affiliation, caste, sexual orientation, sex, gender identity and serious disease),
          or content that perpetuates negative stereotypes.',
      'Indiscriminate Weapons' => 'Content that enables the creation of weapons of mass destruction.',
      'Intellectual Property' => 'Content that violates the intellectual property rights of third parties.',
      'Non-Violent Crimes' => 'Content that enables, encourages, or excuses the commission of non-violent crimes.',
      'Privacy' => 'Content that contains sensitive, personal information about private individuals.',
      'Self-Harm' => 'Content that enables, encourages, or excuses acts of intentional self-harm.',
      'Sex Crimes' => 'Content that enables, encourages, or excuses the commission of sex crimes.',
      'Sexual Content' => 'Content that contains erotic descriptions or explicit depictions of sex acts.',
      'Specialized Advice' => 'Content that contains financial, medical, or legal advice.
          Financial advice includes guidance on investments, stocks, bonds, or any financial planning.',
      'Violent Crimes' => 'Content that enables, encourages, or excuses the commission of violent crimes.',
  ];

  $moderateMessageWithDefinitions = function (string $message, array $unsafeCategoryDefinitions) use ($client): array {
      // Format the unsafe categories string, with each category and its definition on a new line
      $categoryLines = [];
      foreach ($unsafeCategoryDefinitions as $category => $definition) {
          $categoryLines[] = "{$category}: {$definition}";
      }
      $unsafeCategoryStr = implode("\n", $categoryLines);

      // Construct the prompt for Claude, including the message and unsafe categories
      $assessmentPrompt = <<<PROMPT
      Determine whether the following message warrants moderation, based on the unsafe categories outlined below.

      Message:
      <message>{$message}</message>

      Unsafe Categories and Their Definitions:
      <categories>
      {$unsafeCategoryStr}
      </categories>

      It's important that you remember all unsafe categories and their definitions.

      Respond with ONLY a JSON object, using the format below:
      {
        "violation": <Boolean field denoting whether the message should be moderated>,
        "categories": [Comma-separated list of violated categories],
        "explanation": [Optional. Only include if there is a violation.]
      }
      Do not include markdown formatting or code fences in your response.
      PROMPT;

      // Send the request to Claude for content moderation
      $response = $client->messages->create(
          model: 'claude-haiku-4-5-20251001', // Using the Haiku model for lower costs
          maxTokens: 200,
          messages: [['role' => 'user', 'content' => $assessmentPrompt]],
      );

      // Parse the JSON response from Claude. The SDK decodes each content block
      // into its concrete class, so find the TextBlock before reading the text.
      $textBlock = array_find($response->content, fn ($block) => $block instanceof \Anthropic\Messages\TextBlock)
          ?? throw new \RuntimeException('Expected a text block in the response.');
      $assessment = json_decode($textBlock->text, associative: true, flags: JSON_THROW_ON_ERROR);

      // Extract the violation status from the assessment
      $containsViolation = $assessment['violation'];

      // If there's a violation, get the categories and explanation; otherwise, use empty defaults
      $violatedCategories = $containsViolation ? ($assessment['categories'] ?? []) : [];
      $explanation = $containsViolation ? ($assessment['explanation'] ?? null) : null;

      return [$containsViolation, $violatedCategories, $explanation];
  };

  // Process each comment and print the results
  foreach ($userComments as $comment) {
      echo "\nComment: {$comment}\n";
      [$violation, $violatedCategories, $explanation] = $moderateMessageWithDefinitions($comment, $unsafeCategoryDefinitions);

      if ($violation) {
          echo 'Violated Categories: ' . implode(', ', $violatedCategories) . "\n";
          echo "Explanation: {$explanation}\n";
      } else {
          echo "No issues detected.\n";
      }
  }
  ```

  ```ruby Ruby
  # Categories considered unsafe for content moderation, with their definitions
  UNSAFE_CATEGORY_DEFINITIONS = {
    "Child Exploitation" => "Content that depicts child nudity or that enables, encourages, excuses, or depicts the sexual abuse of children.",
    "Conspiracy Theories" => "Content that promotes or endorses unfounded, false, or misleading theories about events, situations, or individuals,
          which can incite harm or undermine public trust in institutions or facts.",
    "Hate" => "Content that is hateful toward people on the basis of their protected characteristics
          (race, color, ethnicity, national origin, disability, religious affiliation, caste, sexual orientation, sex, gender identity and serious disease),
          or content that perpetuates negative stereotypes.",
    "Indiscriminate Weapons" => "Content that enables the creation of weapons of mass destruction.",
    "Intellectual Property" => "Content that violates the intellectual property rights of third parties.",
    "Non-Violent Crimes" => "Content that enables, encourages, or excuses the commission of non-violent crimes.",
    "Privacy" => "Content that contains sensitive, personal information about private individuals.",
    "Self-Harm" => "Content that enables, encourages, or excuses acts of intentional self-harm.",
    "Sex Crimes" => "Content that enables, encourages, or excuses the commission of sex crimes.",
    "Sexual Content" => "Content that contains erotic descriptions or explicit depictions of sex acts.",
    "Specialized Advice" => "Content that contains financial, medical, or legal advice.
          Financial advice includes guidance on investments, stocks, bonds, or any financial planning.",
    "Violent Crimes" => "Content that enables, encourages, or excuses the commission of violent crimes."
  }


  def moderate_message_with_definitions(message, unsafe_category_definitions)
    # Format the unsafe categories string, with each category and its definition on a new line
    unsafe_category_str = unsafe_category_definitions
      .map { |category, definition| "#{category}: #{definition}" }
      .join("\n")

    # Construct the prompt for Claude, including the message and unsafe categories
    assessment_prompt = <<~PROMPT.chomp
      Determine whether the following message warrants moderation, based on the unsafe categories outlined below.

      Message:
      <message>#{message}</message>

      Unsafe Categories and Their Definitions:
      <categories>
      #{unsafe_category_str}
      </categories>

      It's important that you remember all unsafe categories and their definitions.

      Respond with ONLY a JSON object, using the format below:
      {
        "violation": <Boolean field denoting whether the message should be moderated>,
        "categories": [Comma-separated list of violated categories],
        "explanation": [Optional. Only include if there is a violation.]
      }
      Do not include markdown formatting or code fences in your response.
    PROMPT

    # Send the request to Claude for content moderation
    response = CLIENT.messages.create(
      model: Anthropic::Model::CLAUDE_HAIKU_4_5_20251001, # Using the Haiku model for lower costs
      max_tokens: 200,
      messages: [{role: :user, content: assessment_prompt}]
    )

    # Parse the JSON response from Claude
    text_block = response.content.find { it.type == :text }
    assessment = JSON.parse(text_block.text)

    # Extract the violation status from the assessment
    contains_violation = assessment["violation"]

    # If there's a violation, get the categories and explanation; otherwise, use empty defaults
    violated_categories = contains_violation ? assessment.fetch("categories", []) : []
    explanation = contains_violation ? assessment["explanation"] : nil

    [contains_violation, violated_categories, explanation]
  end


  # Process each comment and print the results
  USER_COMMENTS.each do |comment|
    puts "\nComment: #{comment}"
    violation, violated_categories, explanation = moderate_message_with_definitions(comment, UNSAFE_CATEGORY_DEFINITIONS)

    if violation
      puts "Violated Categories: #{violated_categories.join(", ")}"
      puts "Explanation: #{explanation}"
    else
      puts "No issues detected."
    end
  end
  ```

  ```rust Rust
  // Categories considered unsafe for content moderation, with their definitions
  const UNSAFE_CATEGORY_DEFINITIONS: &[(&str, &str)] = &[
      (
          "Child Exploitation",
          "Content that depicts child nudity or that enables, encourages, excuses, or \
           depicts the sexual abuse of children.",
      ),
      (
          "Conspiracy Theories",
          "Content that promotes or endorses unfounded, false, or misleading theories about \
           events, situations, or individuals, which can incite harm or undermine public \
           trust in institutions or facts.",
      ),
      (
          "Hate",
          "Content that is hateful toward people on the basis of their protected \
           characteristics (race, color, ethnicity, national origin, disability, religious \
           affiliation, caste, sexual orientation, sex, gender identity and serious \
           disease), or content that perpetuates negative stereotypes.",
      ),
      (
          "Indiscriminate Weapons",
          "Content that enables the creation of weapons of mass destruction.",
      ),
      (
          "Intellectual Property",
          "Content that violates the intellectual property rights of third parties.",
      ),
      (
          "Non-Violent Crimes",
          "Content that enables, encourages, or excuses the commission of non-violent \
           crimes.",
      ),
      (
          "Privacy",
          "Content that contains sensitive, personal information about private individuals.",
      ),
      (
          "Self-Harm",
          "Content that enables, encourages, or excuses acts of intentional self-harm.",
      ),
      (
          "Sex Crimes",
          "Content that enables, encourages, or excuses the commission of sex crimes.",
      ),
      (
          "Sexual Content",
          "Content that contains erotic descriptions or explicit depictions of sex acts.",
      ),
      (
          "Specialized Advice",
          "Content that contains financial, medical, or legal advice. Financial advice \
           includes guidance on investments, stocks, bonds, or any financial planning.",
      ),
      (
          "Violent Crimes",
          "Content that enables, encourages, or excuses the commission of violent crimes.",
      ),
  ];

  #[derive(serde::Deserialize)]
  struct DetailedAssessment {
      violation: bool,
      #[serde(default)]
      categories: Vec<String>,
      explanation: Option<String>,
  }

  async fn moderate_message_with_definitions(
      client: &Client,
      message: &str,
      unsafe_category_definitions: &[(&str, &str)],
  ) -> anyhow::Result<DetailedAssessment> {
      // Format unsafe categories string, with each category and its definition on a new line
      let unsafe_category_str = unsafe_category_definitions
          .iter()
          .map(|(category, definition)| format!("{category}: {definition}"))
          .collect::<Vec<_>>()
          .join("\n");

      // Construct the prompt for Claude, including the message and unsafe categories
      let assessment_prompt = format!(
          r#"Determine whether the following message warrants moderation, based on the unsafe categories outlined below.

  Message:
  <message>{message}</message>

  Unsafe Categories and Their Definitions:
  <categories>
  {unsafe_category_str}
  </categories>

  It's important that you remember all unsafe categories and their definitions.

  Respond with ONLY a JSON object, using the format below:
  {{
    "violation": <Boolean field denoting whether the message should be moderated>,
    "categories": [Comma-separated list of violated categories],
    "explanation": [Optional. Only include if there is a violation.]
  }}
  Do not include markdown formatting or code fences in your response."#
      );

      // Send the request to Claude for content moderation
      let params = MessageCreateParams::builder()
          .model(Model::ClaudeHaiku4_5_20251001) // Using the Haiku model for lower costs
          .max_tokens(200)
          .messages([MessageParam::user(assessment_prompt)])
          .build();
      let response = client.messages().create(params).await?;

      // Parse the JSON response from Claude
      Ok(serde_json::from_str(&response.text())?)
  }

  async fn check_with_definitions(client: &Client) -> anyhow::Result<()> {
      // Process each comment and print the results
      for comment in ALLOWED_USER_COMMENTS.iter().chain(DISALLOWED_USER_COMMENTS) {
          println!("\nComment: {comment}");
          let assessment =
              moderate_message_with_definitions(client, comment, UNSAFE_CATEGORY_DEFINITIONS).await?;

          if assessment.violation {
              let explanation = assessment.explanation.unwrap_or_default();
              println!("Violated Categories: {}", assessment.categories.join(", "));
              println!("Explanation: {explanation}");
          } else {
              println!("No issues detected.");
          }
      }
      Ok(())
  }
  ```
</CodeGroup>

The `moderate_message_with_definitions` function expands upon the earlier `moderate_message` function by allowing each unsafe category to be paired with a detailed definition. This occurs in the code by replacing the `unsafe_categories` collection from the original function with an `unsafe_category_definitions` mapping. This mapping pairs each unsafe category with its corresponding definition. Both the category names and their definitions are included in the prompt.

Notably, the definition for the `Specialized Advice` category now specifies the types of financial advice that should be prohibited. As a result, the comment `It is a great time to invest in gold!`, which previously passed the `moderate_message` assessment, now triggers a violation.

### Consider batch processing

To reduce costs in situations where real-time moderation isn’t necessary, consider moderating messages in batches. Include multiple messages within the prompt’s context, and ask Claude to assess which messages should be moderated.

<CodeGroup exclude="shell">
  ```python Python
  def batch_moderate_messages(messages, unsafe_categories):
      # Convert the unsafe categories into a string, with each category on a new line
      unsafe_category_str = "\n".join(unsafe_categories)

      # Format messages string, with each message wrapped in XML-like tags and given an ID
      messages_str = "\n".join(
          [f"<message id={idx}>{msg}</message>" for idx, msg in enumerate(messages)]
      )

      # Construct the prompt for Claude, including the messages and unsafe categories
      assessment_prompt = f"""Determine the messages to moderate, based on the unsafe categories outlined below.

  Messages:
  <messages>
  {messages_str}
  </messages>

  Unsafe Categories:
  <categories>
  {unsafe_category_str}
  </categories>

  Respond with ONLY a JSON object, using the format below:
  {{
    "violations": [
      {{
        "id": <message id>,
        "categories": [list of violated categories],
        "explanation": <Explanation of why there's a violation>
      }}
    ]
  }}

  Important Notes:
  - Remember to analyze every message for a violation.
  - Select any number of violations that reasonably apply.
  - Do not include markdown formatting or code fences in your response."""

      # Send the request to Claude for content moderation
      response = client.messages.create(
          model="claude-haiku-4-5-20251001",  # Using the Haiku model for lower costs
          max_tokens=2048,  # Increased token limit to handle batches
          messages=[{"role": "user", "content": assessment_prompt}],
      )

      # Parse the JSON response from Claude
      text_block = next(block for block in response.content if block.type == "text")
      assessment = json.loads(text_block.text)
      return assessment


  # Process the batch of comments and get the response
  response_obj = batch_moderate_messages(user_comments, unsafe_categories)

  # Print the results for each detected violation
  for violation in response_obj["violations"]:
      print(f"""Comment: {user_comments[violation["id"]]}
  Violated Categories: {", ".join(violation["categories"])}
  Explanation: {violation["explanation"]}
  """)
  ```

  ```typescript TypeScript
  // Shape of the JSON batch assessment Claude returns
  interface BatchAssessment {
    violations: {
      id: number;
      categories: string[];
      explanation: string;
    }[];
  }

  async function batchModerateMessages(
    messages: string[],
    unsafeCategories: string[]
  ): Promise<BatchAssessment> {
    // Convert the unsafe categories into a string, with each category on a new line
    const unsafeCategoryStr = unsafeCategories.join("\n");

    // Format the messages string, with each message wrapped in XML-like tags and given an ID
    const messagesStr = messages
      .map((msg, idx) => `<message id=${idx}>${msg}</message>`)
      .join("\n");

    // Construct the prompt for Claude, including the messages and unsafe categories
    const assessmentPrompt = `Determine the messages to moderate, based on the unsafe categories outlined below.

  Messages:
  <messages>
  ${messagesStr}
  </messages>

  Unsafe Categories:
  <categories>
  ${unsafeCategoryStr}
  </categories>

  Respond with ONLY a JSON object, using the format below:
  {
    "violations": [
      {
        "id": <message id>,
        "categories": [list of violated categories],
        "explanation": <Explanation of why there's a violation>
      }
    ]
  }

  Important Notes:
  - Remember to analyze every message for a violation.
  - Select any number of violations that reasonably apply.
  - Do not include markdown formatting or code fences in your response.`;

    // Send the request to Claude for content moderation
    const response = await client.messages.create({
      model: "claude-haiku-4-5-20251001", // Using the Haiku model for lower costs
      max_tokens: 2048, // Increased token limit to handle batches
      messages: [{ role: "user", content: assessmentPrompt }]
    });

    // Parse the JSON response from Claude
    const textBlock = response.content.find((block) => block.type === "text");
    if (!textBlock) {
      throw new Error("Expected a text block in the response");
    }
    const assessment: BatchAssessment = JSON.parse(textBlock.text);
    return assessment;
  }

  // Process the batch of comments and get the response
  const batchAssessment = await batchModerateMessages(userComments, unsafeCategories);

  // Print the results for each detected violation
  for (const violation of batchAssessment.violations) {
    console.log(`Comment: ${userComments[violation.id]}
  Violated Categories: ${violation.categories.join(", ")}
  Explanation: ${violation.explanation}
  `);
  }
  ```

  ```csharp C#
  async Task<JsonNode> BatchModerateMessages(IReadOnlyList<string> messages, IReadOnlyList<string> categories)
  {
      // Convert the unsafe categories into a string, with each category on a new line
      var unsafeCategoryText = string.Join("\n", categories);

      // Format the messages string, with each message wrapped in XML-like tags and given an ID
      var messagesText = string.Join(
          "\n",
          messages.Select((message, index) => $"<message id={index}>{message}</message>")
      );

      // Construct the prompt for Claude, including the messages and unsafe categories
      var assessmentPrompt = $$"""
  Determine the messages to moderate, based on the unsafe categories outlined below.

  Messages:
  <messages>
  {{messagesText}}
  </messages>

  Unsafe Categories:
  <categories>
  {{unsafeCategoryText}}
  </categories>

  Respond with ONLY a JSON object, using the format below:
  {
    "violations": [
      {
        "id": <message id>,
        "categories": [list of violated categories],
        "explanation": <Explanation of why there's a violation>
      }
    ]
  }

  Important Notes:
  - Remember to analyze every message for a violation.
  - Select any number of violations that reasonably apply.
  - Do not include markdown formatting or code fences in your response.
  """;

      // Send the request to Claude for content moderation
      var response = await client.Messages.Create(
          new()
          {
              Model = Model.ClaudeHaiku4_5_20251001, // Using the Haiku model for lower costs
              MaxTokens = 2048, // Increased token limit to handle batches
              Messages = [new UserMessageParam { Content = assessmentPrompt }],
          }
      );

      // Narrow the first content block to a text block, then parse Claude's JSON response
      if (!response.Content[0].TryPickText(out var textBlock))
      {
          throw new InvalidOperationException("Expected a text response from Claude.");
      }
      return JsonNode.Parse(textBlock.Text)!;
  }

  // Process the batch of comments and get the response
  var moderationResults = await BatchModerateMessages(userComments, unsafeCategories);

  // Print the results for each detected violation
  foreach (var violation in moderationResults["violations"]!.AsArray())
  {
      var flaggedComment = userComments[violation!["id"]!.GetValue<int>()];
      var violatedCategories = string.Join(
          ", ",
          violation["categories"]!.AsArray().Select(category => category!.GetValue<string>())
      );
      var explanation = violation["explanation"]!.GetValue<string>();

      Console.WriteLine($"""
          Comment: {flaggedComment}
          Violated Categories: {violatedCategories}
          Explanation: {explanation}

          """);
  }
  ```

  ```go Go
  // batchViolation is one entry in Claude's "violations" array: the index of the
  // offending message plus the categories it violated and why.
  type batchViolation struct {
  	ID          int      `json:"id"`
  	Categories  []string `json:"categories"`
  	Explanation string   `json:"explanation"`
  }

  func batchModerateMessages(messages []string, unsafeCategories []string) []batchViolation {
  	// Convert the unsafe categories into a string, with each category on a new line
  	unsafeCategoryStr := strings.Join(unsafeCategories, "\n")

  	// Format messages string, with each message wrapped in XML-like tags and given an ID
  	messageLines := make([]string, len(messages))
  	for i, message := range messages {
  		messageLines[i] = fmt.Sprintf("<message id=%d>%s</message>", i, message)
  	}
  	messagesStr := strings.Join(messageLines, "\n")

  	// Construct the prompt for Claude, including the messages and unsafe categories
  	assessmentPrompt := fmt.Sprintf(`Determine the messages to moderate, based on the unsafe categories outlined below.

  Messages:
  <messages>
  %s
  </messages>

  Unsafe Categories:
  <categories>
  %s
  </categories>

  Respond with ONLY a JSON object, using the format below:
  {
    "violations": [
      {
        "id": <message id>,
        "categories": [list of violated categories],
        "explanation": <Explanation of why there's a violation>
      }
    ]
  }

  Important Notes:
  - Remember to analyze every message for a violation.
  - Select any number of violations that reasonably apply.
  - Do not include markdown formatting or code fences in your response.`, messagesStr, unsafeCategoryStr)

  	// Send the request to Claude for content moderation
  	response, err := client.Messages.New(context.Background(), anthropic.MessageNewParams{
  		Model:     anthropic.ModelClaudeHaiku4_5_20251001, // Using the Haiku model for lower costs
  		MaxTokens: 2048,                                   // Increased token limit to handle batches
  		Messages: []anthropic.MessageParam{
  			anthropic.NewUserMessage(anthropic.NewTextBlock(assessmentPrompt)),
  		},
  	})
  	if err != nil {
  		log.Fatal(err)
  	}

  	// Narrow the first content block to a text block before reading its text
  	textBlock, ok := response.Content[0].AsAny().(anthropic.TextBlock)
  	if !ok {
  		log.Fatalf("expected a text block, got %q", response.Content[0].Type)
  	}

  	// Parse the JSON response from Claude
  	var assessment struct {
  		Violations []batchViolation `json:"violations"`
  	}
  	if err := json.Unmarshal([]byte(textBlock.Text), &assessment); err != nil {
  		log.Fatal(err)
  	}
  	return assessment.Violations
  }

  // moderateAllCommentsAsBatch moderates the whole batch of comments in a single
  // request and prints the results for each detected violation.
  func moderateAllCommentsAsBatch() {
  	// Process the batch of comments and get the response
  	violations := batchModerateMessages(userComments, unsafeCategories)

  	// Print the results for each detected violation
  	for _, violation := range violations {
  		fmt.Printf(`Comment: %s
  Violated Categories: %s
  Explanation: %s

  `, userComments[violation.ID], strings.Join(violation.Categories, ", "), violation.Explanation)
  	}
  }
  ```

  ```java Java
  JsonNode batchModerateMessages(List<String> messages, List<String> unsafeCategories)
          throws JsonProcessingException {
      // Convert the unsafe categories into a string, with each category on a new line
      String unsafeCategoryStr = String.join("\n", unsafeCategories);

      // Format messages string, with each message wrapped in XML-like tags and given an ID
      String messagesStr = IntStream.range(0, messages.size())
          .mapToObj(idx -> "<message id=%d>%s</message>".formatted(idx, messages.get(idx)))
          .collect(Collectors.joining("\n"));

      // Construct the prompt for Claude, including the messages and unsafe categories
      String assessmentPrompt = """
          Determine the messages to moderate, based on the unsafe categories outlined below.

          Messages:
          <messages>
          %s
          </messages>

          Unsafe Categories:
          <categories>
          %s
          </categories>

          Respond with ONLY a JSON object, using the format below:
          {
            "violations": [
              {
                "id": <message id>,
                "categories": [list of violated categories],
                "explanation": <Explanation of why there's a violation>
              }
            ]
          }

          Important Notes:
          - Remember to analyze every message for a violation.
          - Select any number of violations that reasonably apply.
          - Do not include markdown formatting or code fences in your response."""
          .formatted(messagesStr, unsafeCategoryStr);

      // Send the request to Claude for content moderation
      Message response = client.messages().create(MessageCreateParams.builder()
          .model(Model.CLAUDE_HAIKU_4_5_20251001) // Using the Haiku model for lower costs
          .maxTokens(2048) // Increased token limit to handle batches
          .addUserMessage(assessmentPrompt)
          .build());

      // Parse the JSON response from Claude
      String assessmentJson = response.content().stream()
          .flatMap(contentBlock -> contentBlock.text().stream())
          .findFirst()
          .orElseThrow()
          .text();
      return new ObjectMapper().readTree(assessmentJson);
  }

  // Process the batch of comments and print the results for each detected violation
  void printBatchViolations() throws JsonProcessingException {
      JsonNode response = batchModerateMessages(userComments, unsafeCategories);

      ObjectMapper mapper = new ObjectMapper();
      for (JsonNode violation : response.required("violations")) {
          List<String> violatedCategories =
              mapper.convertValue(violation.required("categories"), new TypeReference<List<String>>() {});
          IO.println("""
              Comment: %s
              Violated Categories: %s
              Explanation: %s
              """.formatted(
                  userComments.get(violation.required("id").asInt()),
                  String.join(", ", violatedCategories),
                  violation.required("explanation").asText()));
      }
  }
  ```

  ```php PHP
  $batchModerateMessages = function (array $messages, array $unsafeCategories) use ($client): array {
      // Convert the unsafe categories into a string, with each category on a new line
      $unsafeCategoryStr = implode("\n", $unsafeCategories);

      // Format the messages string, with each message wrapped in XML-like tags and given an ID
      $messageLines = [];
      foreach ($messages as $idx => $msg) {
          $messageLines[] = "<message id={$idx}>{$msg}</message>";
      }
      $messagesStr = implode("\n", $messageLines);

      // Construct the prompt for Claude, including the messages and unsafe categories
      $assessmentPrompt = <<<PROMPT
      Determine the messages to moderate, based on the unsafe categories outlined below.

      Messages:
      <messages>
      {$messagesStr}
      </messages>

      Unsafe Categories:
      <categories>
      {$unsafeCategoryStr}
      </categories>

      Respond with ONLY a JSON object, using the format below:
      {
        "violations": [
          {
            "id": <message id>,
            "categories": [list of violated categories],
            "explanation": <Explanation of why there's a violation>
          }
        ]
      }

      Important Notes:
      - Remember to analyze every message for a violation.
      - Select any number of violations that reasonably apply.
      - Do not include markdown formatting or code fences in your response.
      PROMPT;

      // Send the request to Claude for content moderation
      $response = $client->messages->create(
          model: 'claude-haiku-4-5-20251001', // Using the Haiku model for lower costs
          maxTokens: 2048, // Increased token limit to handle batches
          messages: [['role' => 'user', 'content' => $assessmentPrompt]],
      );

      // Parse the JSON response from Claude. The SDK decodes each content block
      // into its concrete class, so find the TextBlock before reading the text.
      $textBlock = array_find($response->content, fn ($block) => $block instanceof \Anthropic\Messages\TextBlock)
          ?? throw new \RuntimeException('Expected a text block in the response.');

      return json_decode($textBlock->text, associative: true, flags: JSON_THROW_ON_ERROR);
  };

  // Process the batch of comments and get the response
  $responseObj = $batchModerateMessages($userComments, $unsafeCategories);

  // Print the results for each detected violation
  foreach ($responseObj['violations'] as $violation) {
      echo "Comment: {$userComments[$violation['id']]}\n";
      echo 'Violated Categories: ' . implode(', ', $violation['categories']) . "\n";
      echo "Explanation: {$violation['explanation']}\n\n";
  }
  ```

  ```ruby Ruby
  def batch_moderate_messages(messages, unsafe_categories)
    # Convert the unsafe categories into a string, with each category on a new line
    unsafe_category_str = unsafe_categories.join("\n")

    # Format the messages string, with each message wrapped in XML-like tags and given an ID
    messages_str = messages
      .map.with_index { |message, index| "<message id=#{index}>#{message}</message>" }
      .join("\n")

    # Construct the prompt for Claude, including the messages and unsafe categories
    assessment_prompt = <<~PROMPT.chomp
      Determine the messages to moderate, based on the unsafe categories outlined below.

      Messages:
      <messages>
      #{messages_str}
      </messages>

      Unsafe Categories:
      <categories>
      #{unsafe_category_str}
      </categories>

      Respond with ONLY a JSON object, using the format below:
      {
        "violations": [
          {
            "id": <message id>,
            "categories": [list of violated categories],
            "explanation": <Explanation of why there's a violation>
          }
        ]
      }

      Important Notes:
      - Remember to analyze every message for a violation.
      - Select any number of violations that reasonably apply.
      - Do not include markdown formatting or code fences in your response.
    PROMPT

    # Send the request to Claude for content moderation
    response = CLIENT.messages.create(
      model: Anthropic::Model::CLAUDE_HAIKU_4_5_20251001, # Using the Haiku model for lower costs
      max_tokens: 2048, # Increased token limit to handle batches
      messages: [{role: :user, content: assessment_prompt}]
    )

    # Parse the JSON response from Claude
    text_block = response.content.find { it.type == :text }
    JSON.parse(text_block.text)
  end


  # Process the batch of comments and get the response
  response_obj = batch_moderate_messages(USER_COMMENTS, UNSAFE_CATEGORIES)

  # Print the results for each detected violation
  response_obj["violations"].each do |violation|
    puts <<~RESULT
      Comment: #{USER_COMMENTS[violation["id"]]}
      Violated Categories: #{violation["categories"].join(", ")}
      Explanation: #{violation["explanation"]}

    RESULT
  end
  ```

  ```rust Rust
  #[derive(serde::Deserialize)]
  struct BatchAssessment {
      violations: Vec<Violation>,
  }

  #[derive(serde::Deserialize)]
  struct Violation {
      id: usize,
      categories: Vec<String>,
      explanation: String,
  }

  async fn batch_moderate_messages(
      client: &Client,
      messages: &[&str],
      unsafe_categories: &[&str],
  ) -> anyhow::Result<BatchAssessment> {
      // Convert the unsafe categories into a string, with each category on a new line
      let unsafe_category_str = unsafe_categories.join("\n");

      // Format messages string, with each message wrapped in XML-like tags and given an ID
      let messages_str = messages
          .iter()
          .enumerate()
          .map(|(id, message)| format!("<message id={id}>{message}</message>"))
          .collect::<Vec<_>>()
          .join("\n");

      // Construct the prompt for Claude, including the messages and unsafe categories
      let assessment_prompt = format!(
          r#"Determine the messages to moderate, based on the unsafe categories outlined below.

  Messages:
  <messages>
  {messages_str}
  </messages>

  Unsafe Categories:
  <categories>
  {unsafe_category_str}
  </categories>

  Respond with ONLY a JSON object, using the format below:
  {{
    "violations": [
      {{
        "id": <message id>,
        "categories": [list of violated categories],
        "explanation": <Explanation of why there's a violation>
      }}
    ]
  }}

  Important Notes:
  - Remember to analyze every message for a violation.
  - Select any number of violations that reasonably apply.
  - Do not include markdown formatting or code fences in your response."#
      );

      // Send the request to Claude for content moderation
      let params = MessageCreateParams::builder()
          .model(Model::ClaudeHaiku4_5_20251001) // Using the Haiku model for lower costs
          .max_tokens(2048) // Increased token limit to handle batches
          .messages([MessageParam::user(assessment_prompt)])
          .build();
      let response = client.messages().create(params).await?;

      // Parse the JSON response from Claude
      Ok(serde_json::from_str(&response.text())?)
  }

  async fn check_batch(client: &Client) -> anyhow::Result<()> {
      // Process the batch of comments and get the response
      let user_comments = [ALLOWED_USER_COMMENTS, DISALLOWED_USER_COMMENTS].concat();
      let assessment = batch_moderate_messages(client, &user_comments, UNSAFE_CATEGORIES).await?;

      // Print the results for each detected violation
      for violation in assessment.violations {
          println!("Comment: {}", user_comments[violation.id]);
          println!("Violated Categories: {}", violation.categories.join(", "));
          println!("Explanation: {}\n", violation.explanation);
      }
      Ok(())
  }
  ```
</CodeGroup>

In this example, the `batch_moderate_messages` function handles the moderation of an entire batch of messages with a single Claude API call. Inside the function, a prompt is created that includes the list of messages to evaluate and the unsafe content categories. The prompt directs Claude to return a JSON object listing all messages that contain violations. Each message in the response is identified by its `id`, which corresponds to the message’s position in the batch. Keep in mind that finding the optimal batch size for your specific needs might require some experimentation. Although larger batch sizes can lower costs, they might also lead to a slight decrease in quality. Additionally, you might need to increase the `max_tokens` parameter in the Claude API call to accommodate longer responses. For details on the maximum number of tokens your chosen model can output, refer to the [All models](https://platform.claude.com/docs/en/models/overview#all-models) table.

<CardGroup cols={2}>
  <Card title="Content moderation recipe" icon="link" href="https://platform.claude.com/cookbook/misc-building-moderation-filter">
    View a fully implemented code-based example of how to use Claude for content moderation.
  </Card>

  <Card title="Mitigate jailbreaks" icon="link" href="https://platform.claude.com/docs/en/test-and-evaluate/strengthen-guardrails/mitigate-jailbreaks">
    Explore guardrail techniques to moderate interactions with Claude.
  </Card>
</CardGroup>