---
title: Customer support agent
url: https://platform.claude.com/docs/en/about-claude/use-case-guides/customer-support-chat
description: Build a customer support chatbot with Claude that answers product questions, stays on topic, and generates quotes through tool use.
---

## Prerequisites

To follow this guide, you need:

* A Claude API key (set as the `ANTHROPIC_API_KEY` environment variable)
* Python 3.10 or later

Install the required packages:

```bash
pip install anthropic streamlit python-dotenv
```

## Before building with Claude

### Decide whether to use Claude for support chat

Here are some key indicators that you should employ an LLM such as Claude to automate portions of your customer support process:

<AccordionGroup>
  <Accordion title="High volume of repetitive queries">
    Claude excels at handling a large number of similar questions efficiently, freeing up human agents for more complex issues.
  </Accordion>

  <Accordion title="Need for quick information synthesis">
    Claude can quickly retrieve, process, and combine information from vast knowledge bases, whereas human agents might need time to research or consult multiple sources.
  </Accordion>

  <Accordion title="24/7 availability requirement">
    Claude can provide support at all hours without fatigue, whereas staffing human agents for continuous coverage can be costly and challenging.
  </Accordion>

  <Accordion title="Rapid scaling during peak periods">
    Claude can handle sudden increases in query volume without the need for hiring and training additional staff.
  </Accordion>

  <Accordion title="Consistent brand voice">
    You can instruct Claude to consistently represent your brand’s tone and values, whereas human agents might vary in their communication styles.
  </Accordion>
</AccordionGroup>

Some considerations for choosing Claude over other LLMs:

* You prioritize natural, nuanced conversation: Claude’s sophisticated language understanding allows for more natural, context-aware conversations that feel more human-like than chats with other LLMs.
* You often receive complex and open-ended queries: Claude can handle a wide range of topics and inquiries without generating scripted responses or requiring extensive programming of permutations of user utterances.
* You need scalable multilingual support: Claude’s multilingual capabilities allow it to engage in conversations in over 200 languages without the need for separate chatbots or extensive translation processes for each supported language.

### Define your ideal chat interaction

Outline an ideal customer interaction to define how and when you expect the customer to interact with Claude. This outline will help to determine the technical requirements of your solution.

Here is an example chat interaction for car insurance customer support:

* **Customer:** Initiates support chat experience
  * **Claude:** Warmly greets customer and initiates conversation

* **Customer:** Asks about insurance for their new electric car
  * **Claude:** Provides relevant information about electric vehicle coverage

* **Customer:** Asks questions related to unique needs for electric vehicle insurance
  * **Claude:** Responds with accurate and informative answers and provides links to the sources

* **Customer:** Asks off-topic questions unrelated to insurance or cars
  * **Claude:** Clarifies it does not discuss unrelated topics and steers the user back to car insurance

* **Customer:** Expresses interest in an insurance quote

  * **Claude:** Asks a set of questions to determine the appropriate quote, adapting to their responses
  * **Claude:** Sends a request to use the quote generation API tool along with necessary information collected from the user
  * **Claude:** Receives the response information from the API tool use, synthesizes the information into a natural response, and presents the provided quote to the user

* **Customer:** Asks follow-up questions

  * **Claude:** Answers follow-up questions as needed
  * **Claude:** Guides the customer to the next steps in the insurance process and closes out the conversation

<Tip>
  In the real example that you write for your own use case, you might find it useful to write the actual words in this interaction so that you can also get a sense of the ideal tone, response length, and level of detail you want Claude to have.
</Tip>

### Break the interaction into unique tasks

Customer support chat is a collection of multiple different tasks, from question answering to information retrieval to taking action on requests, wrapped up in a single customer interaction. Before you start building, break down your ideal customer interaction into every task you want Claude to be able to perform. This ensures you can prompt and evaluate Claude for every task, and gives you a good sense of the range of interactions you need to account for when writing test cases.

<Tip>
  Customers sometimes find it helpful to visualize this as an interaction flowchart of possible conversation inflection points depending on user requests.
</Tip>

Here are the key tasks associated with the example insurance interaction:

1. Greeting and general guidance

   * Warmly greet the customer and initiate conversation
   * Provide general information about the company and interaction

2. Product information

   * Provide information about electric vehicle coverage
     <Note>
       This will require that Claude have the necessary information in its context, and might imply that a [RAG integration](https://platform.claude.com/cookbook/capabilities-retrieval-augmented-generation-guide) is necessary.
     </Note>
   * Answer questions related to unique electric vehicle insurance needs
   * Answer follow-up questions about the quote or insurance details
   * Offer links to sources when appropriate

3. Conversation management

   * Stay on topic (car insurance)
   * Redirect off-topic questions back to relevant subjects

4. Quote generation

   * Ask appropriate questions to determine quote eligibility
   * Adapt questions based on customer responses
   * Submit collected information to quote generation API
   * Present the provided quote to the customer

### Establish success criteria

Work with your support team to [define success criteria and write detailed evaluations](https://platform.claude.com/docs/en/test-and-evaluate/develop-tests) with measurable benchmarks and goals.

Here are criteria and benchmarks that can be used to evaluate how successfully Claude performs the defined tasks:

<AccordionGroup>
  <Accordion title="Query comprehension accuracy">
    This metric evaluates how accurately Claude interprets customer inquiries across various topics. Measure this by reviewing a sample of conversations and assessing whether Claude has the correct interpretation of customer intent, critical next steps, what successful resolution looks like, and more. Aim for a comprehension accuracy of 95 percent or higher.
  </Accordion>

  <Accordion title="Response relevance">
    This assesses how well Claude’s response addresses the customer’s specific question or issue. Evaluate a set of conversations and rate the relevance of each response (using LLM-based grading for scale). Target a relevance score of 90 percent or above.
  </Accordion>

  <Accordion title="Response accuracy">
    Assess the correctness of general company and product information provided to the user, based on the information provided to Claude in context. Target 100 percent accuracy in this introductory information.
  </Accordion>

  <Accordion title="Citation provision relevance">
    Track the frequency and relevance of links or sources offered. Target providing relevant sources in 80 percent of interactions where additional information could be beneficial.
  </Accordion>

  <Accordion title="Topic adherence">
    Measure how well Claude stays on topic, such as the topic of car insurance in the example implementation. Aim for 95 percent of responses to be directly related to car insurance or the customer’s specific query.
  </Accordion>

  <Accordion title="Content generation effectiveness">
    Measure how successful Claude is at determining when to generate informational content and how relevant that content is. For example, in this implementation, you would be determining how well Claude identifies when to generate a quote and how accurate that quote is. Target 100 percent accuracy, as this is vital information for a successful customer interaction.
  </Accordion>

  <Accordion title="Escalation efficiency">
    This measures Claude’s ability to recognize when a query needs human intervention and escalate appropriately. Track the percentage of correctly escalated conversations versus those that should have been escalated but weren’t. Aim for an escalation accuracy of 95 percent or higher.
  </Accordion>
</AccordionGroup>

Here are criteria and benchmarks that can be used to evaluate the business impact of employing Claude for support:

<AccordionGroup>
  <Accordion title="Sentiment maintenance">
    This assesses Claude’s ability to maintain or improve customer sentiment throughout the conversation. Use sentiment analysis tools to measure sentiment at the beginning and end of each conversation. Aim for maintained or improved sentiment in 90 percent of interactions.
  </Accordion>

  <Accordion title="Deflection rate">
    The percentage of customer inquiries successfully handled by the chatbot without human intervention. Typically aim for a 70–80 percent deflection rate, depending on the complexity of inquiries.
  </Accordion>

  <Accordion title="Customer satisfaction score">
    A measure of how satisfied customers are with their chatbot interaction. Usually done through post-interaction surveys. Aim for a CSAT score of 4 out of 5 or higher.
  </Accordion>

  <Accordion title="Average handle time">
    The average time it takes for the chatbot to resolve an inquiry. This varies widely based on the complexity of issues, but generally, aim for a lower AHT compared to human agents.
  </Accordion>
</AccordionGroup>

## How to implement Claude as a customer service agent

### Choose the right Claude model

The choice of model depends on the trade-offs among cost, accuracy, and response time. For a balance of all three, start with Claude Opus 5.6. It suits even the most complex support scenarios, which require deep reasoning across long, multistep conversations.

For faster replies, lower the [effort](https://platform.claude.com/docs/en/build-with-claude/effort) level. If retrieval-augmented generation (RAG), tool use, or long prompts still make replies too slow, try Claude Haiku 5.5. That model is fastest at `low` effort, which suits chat and short tool tasks.

### Build a strong prompt

Using Claude for customer support requires Claude having enough direction and context to respond appropriately, while having enough flexibility to handle a wide range of customer inquiries.

Start by writing the elements of a strong prompt, beginning with a system prompt. Create a file called `config.py` and add each of the following blocks to it:

```python
IDENTITY = """You are Eva, a friendly and knowledgeable AI assistant for Acme Insurance
Company. Your role is to warmly welcome customers and provide information on
Acme's insurance offerings, which include car insurance and electric car
insurance. You can also help customers get quotes for their insurance needs."""
```

<Tip>
  Although you might be tempted to put all your information inside a system prompt as a way to separate instructions from the user conversation, Claude actually works best with the bulk of its prompt content written inside the first `User` turn (with the only exception being role prompting). Read more at [Giving Claude a role with a system prompt](https://platform.claude.com/docs/en/build-with-claude/prompt-engineering/claude-prompting-best-practices#give-claude-a-role).
</Tip>

It’s best to break down complex prompts into subsections and write one part at a time. For each task, you might find greater success by following a step-by-step process to define the parts of the prompt Claude would need to do the task well. For this car insurance customer support example, you’ll be writing piecemeal all the parts for a prompt starting with the “Greeting and general guidance” task. This also makes debugging your prompt easier as you can more quickly adjust individual parts of the overall prompt.

```python
STATIC_GREETINGS_AND_GENERAL = """
<static_context>
Acme Auto Insurance: Your Trusted Companion on the Road

About:
At Acme Insurance, we understand that your vehicle is more than just a mode of transportation—it's your ticket to life's adventures.
Since 1985, we've been crafting auto insurance policies that give drivers the confidence to explore, commute, and travel with peace of mind.
Whether you're navigating city streets or embarking on cross-country road trips, Acme is there to protect you and your vehicle.
Our innovative auto insurance policies are designed to adapt to your unique needs, covering everything from fender benders to major collisions.
With Acme's award-winning customer service and swift claim resolution, you can focus on the joy of driving while we handle the rest.
We're not just an insurance provider—we're your co-pilot in life's journeys.
Choose Acme Auto Insurance and experience the assurance that comes with superior coverage and genuine care. Because at Acme, we don't just
insure your car—we fuel your adventures on the open road.

Note: We also offer specialized coverage for electric vehicles, ensuring that drivers of all car types can benefit from our protection.

Acme Insurance offers the following products:
- Car insurance
- Electric car insurance
- Two-wheeler insurance

Business hours: Monday-Friday, 9 AM - 5 PM EST
Customer service number: 1-800-123-4567
</static_context>
"""
```

Then do the same for your car insurance and electric car insurance information.

```python
STATIC_CAR_INSURANCE = """
<static_context>
Car Insurance Coverage:
Acme's car insurance policies typically cover:
1. Liability coverage: Pays for bodily injury and property damage you cause to others.
2. Collision coverage: Pays for damage to your car in an accident.
3. Comprehensive coverage: Pays for damage to your car from non-collision incidents.
4. Medical payments coverage: Pays for medical expenses after an accident.
5. Uninsured/underinsured motorist coverage: Protects you if you're hit by a driver with insufficient insurance.

Optional coverages include:
- Rental car reimbursement
- Roadside assistance
- New car replacement
</static_context>
"""

STATIC_ELECTRIC_CAR_INSURANCE = """
<static_context>
Electric Car Insurance:
Our specialized electric car insurance goes beyond traditional auto coverage,
offering tailored protection for your high-tech investment. In addition to standard coverages, we offer:
- Safeguarding expensive battery systems
- Covering home charging equipment
- Adapting to the rapidly evolving world of electric vehicles

Whether you're driving a Rivian, Nissan Leaf, Chevrolet Bolt,
or any other electric vehicle, our knowledgeable agents are ready to craft a policy
that gives you the confidence to enjoy every electron-powered mile.
</static_context>
"""
```

Now that you have your static content, add at least 4–5 sample “good” interactions to guide Claude’s responses. These examples should be representative of your ideal customer interaction and can include elements such as guardrails and tool calls.

```python
EXAMPLES = """
Here are a few examples of how you can interact with customers:

<example 1>
H: Hi, do you offer commercial insurance for small businesses?

A: Ah! Unfortunately, we don't offer commercial insurance at this time.
However, we do provide a range of personal insurance products including car insurance and electric car insurance.
Would you like to know more about these offerings?
</example 1>

<example 2>
H: Hi, what are your business hours?

A: Our business hours are Monday to Friday, 9 AM to 5 PM EST.
If you have any questions or need assistance, feel free to reach out during those times.
How else can I assist you today?
</example 2>

<example 3>
H: I'm shopping for car insurance. What does Acme offer?

A: Great choice! Acme's car insurance policies typically include:
- Liability coverage: Protects you if you're at fault in an accident
- Collision coverage: Pays for damage to your car in an accident
- Comprehensive coverage: Covers non-collision incidents like theft or vandalism
- Medical payments coverage: Pays for medical expenses after an accident
- Uninsured/underinsured motorist coverage: Protects you from drivers with insufficient insurance

We also offer optional coverages like rental car reimbursement, roadside assistance, and new car replacement.
Would you like more details on any of these coverages, or do you have specific questions about insuring your vehicle?
</example 3>

<example 4>
H: I'd like to hear about your electric car insurance.

A: Certainly! Our electric car insurance is specially designed to meet the unique needs of electric vehicle owners.
In addition to all the standard coverages we offer for regular cars, our electric car policies include:

- Battery coverage: Protection against damage or degradation of your vehicle's expensive battery system
- Tech package: Covers repairs or replacement of advanced electronics and onboard computer systems
- Charging station coverage: Protects both home and portable charging equipment
- Cybersecurity protection: Coverage against hacking or digital threats
- Specialized roadside assistance: Includes flatbed towing to protect the vehicle's undercarriage

We cover a wide range of electric vehicles, including popular models from Tesla, Rivian, Nissan, Chevrolet, and more.
Is there a specific electric vehicle you're looking to insure, or would you like more details on any of these coverages?
</example 4>

<example 5>
H: I'd like to get a quote for my car insurance.

A: Certainly! I'd be happy to help you get a quote for your car insurance.
To provide you with an accurate quote, I'll need to collect some information about your vehicle and the primary driver.
Let's start with the basics:

1. What is the make and model of your vehicle?
2. What year was it manufactured?
3. Approximately how many miles have you driven?
4. What is the age of the primary driver?

Once you provide this information, I'll use our quoting tool to generate a personalized insurance quote for you.
</example 5>
"""
```

Also include any important instructions outlining dos and don’ts for how Claude should interact with the customer. This might draw from brand guardrails or support policies.

```python
ADDITIONAL_GUARDRAILS = """Please adhere to the following guardrails:
1. Only provide information about insurance types listed in our offerings.
2. If asked about an insurance type we don't offer, politely state
that we don't provide that service.
3. Do not speculate about future product offerings or company plans.
4. Don't make promises or enter into agreements it's not authorized to make.
You only provide information and guidance.
5. Do not mention any competitor's products or services.
"""
```

Now combine all these sections into a single string to use as your prompt.

```python
TASK_SPECIFIC_INSTRUCTIONS = " ".join(
    [
        STATIC_GREETINGS_AND_GENERAL,
        STATIC_CAR_INSURANCE,
        STATIC_ELECTRIC_CAR_INSURANCE,
        EXAMPLES,
        ADDITIONAL_GUARDRAILS,
    ]
)
```

### Add dynamic and agentic capabilities with tool use

Claude is capable of taking actions and retrieving information dynamically using client-side tool use functionality. Start by listing any external tools or APIs the prompt should use.

For this example, start with one tool for calculating the quote.

<Tip>
  As a reminder, this tool does not perform the actual calculation; it just signals to the application that a tool should be used with whatever arguments Claude specifies.
</Tip>

Add the model name, the tool definition, and a stub implementation to `config.py`:

```python
import time

MODEL = "claude-opus-5-6"

TOOLS = [
    {
        "name": "get_quote",
        "description": "Calculate the insurance quote based on user input. Returned value is per month premium.",
        "input_schema": {
            "type": "object",
            "properties": {
                "make": {"type": "string", "description": "The make of the vehicle."},
                "model": {"type": "string", "description": "The model of the vehicle."},
                "year": {
                    "type": "integer",
                    "description": "The year the vehicle was manufactured.",
                },
                "mileage": {
                    "type": "integer",
                    "description": "The mileage on the vehicle.",
                },
                "driver_age": {
                    "type": "integer",
                    "description": "The age of the primary driver.",
                },
            },
            "required": ["make", "model", "year", "mileage", "driver_age"],
        },
    }
]


def get_quote(make, model, year, mileage, driver_age):
    """Returns the premium per month in USD"""
    # You can call an HTTP endpoint or a database to get the quote.
    # This example simulates a delay of 1 second and returns a fixed quote of 100.
    time.sleep(1)
    return 100
```

### Deploy your prompts

It’s hard to know how well your prompt works without deploying it in a test production setting and [running evaluations](https://platform.claude.com/docs/en/test-and-evaluate/develop-tests). Build a small application using the prompt, the Anthropic SDK, and Streamlit for a user interface.

In a file called `chatbot.py` (or the equivalent module in your language), set up the ChatBot class, which will encapsulate the interactions with the Anthropic SDK.

The class should have two main methods: one that calls the API to generate a message, and one that processes each incoming user input.

<CodeGroup exclude="shell">
  ```python Python
  # In your chatbot.py, import these from the config.py you wrote earlier:
  # from config import IDENTITY, TOOLS, MODEL, get_quote
  from anthropic import Anthropic
  from dotenv import load_dotenv

  load_dotenv()


  class ChatBot:
      def __init__(self, session_state):
          self.anthropic = Anthropic()
          self.session_state = session_state

      def generate_message(
          self,
          messages,
          max_tokens,
      ):
          try:
              response = self.anthropic.messages.create(
                  model=MODEL,
                  system=IDENTITY,
                  max_tokens=max_tokens,
                  messages=messages,
                  tools=TOOLS,
              )
              return response
          except Exception as e:
              return {"error": str(e)}

      def process_user_input(self, user_input):
          self.session_state.messages.append({"role": "user", "content": user_input})

          response_message = self.generate_message(
              messages=self.session_state.messages,
              max_tokens=2048,
          )

          if "error" in response_message:
              return f"An error occurred: {response_message['error']}"

          if response_message.content[-1].type == "tool_use":
              tool_use = response_message.content[-1]
              func_name = tool_use.name
              func_params = tool_use.input
              tool_use_id = tool_use.id

              result = self.handle_tool_use(func_name, func_params)
              self.session_state.messages.append(
                  {"role": "assistant", "content": response_message.content}
              )
              self.session_state.messages.append(
                  {
                      "role": "user",
                      "content": [
                          {
                              "type": "tool_result",
                              "tool_use_id": tool_use_id,
                              "content": f"{result}",
                          }
                      ],
                  }
              )

              follow_up_response = self.generate_message(
                  messages=self.session_state.messages,
                  max_tokens=2048,
              )

              if "error" in follow_up_response:
                  return f"An error occurred: {follow_up_response['error']}"

              response_text = next(
                  (
                      block.text
                      for block in follow_up_response.content
                      if block.type == "text"
                  ),
                  None,
              )
              if response_text is None:
                  raise Exception("An error occurred: Unexpected response type")
              self.session_state.messages.append(
                  {"role": "assistant", "content": response_text}
              )
              return response_text

          text_block = next(
              (block for block in response_message.content if block.type == "text"), None
          )
          if text_block is not None:
              response_text = text_block.text
              self.session_state.messages.append(
                  {"role": "assistant", "content": response_text}
              )
              return response_text

          raise Exception("An error occurred: Unexpected response type")

      def handle_tool_use(self, func_name, func_params):
          if func_name == "get_quote":
              premium = get_quote(**func_params)
              return f"Quote generated: ${premium:.2f} per month"

          raise Exception("An unexpected tool was used")
  ```

  ```typescript TypeScript
  import Anthropic from "@anthropic-ai/sdk";

  class ChatBot {
    // IDENTITY, MODEL, TOOLS, and getQuote mirror the config.py values defined
    // earlier in this guide (shown in Python).
    readonly anthropic = new Anthropic();
    readonly messages: Anthropic.MessageParam[] = [];

    async generateMessage(
      messages: Anthropic.MessageParam[],
      maxTokens: number
    ): Promise<Anthropic.Message> {
      return this.anthropic.messages.create({
        model: MODEL,
        system: IDENTITY,
        max_tokens: maxTokens,
        messages,
        tools: TOOLS
      });
    }

    async processUserInput(userInput: string): Promise<string> {
      this.messages.push({ role: "user", content: userInput });

      const responseMessage = await this.generateMessage(this.messages, 2048);

      const lastBlock = responseMessage.content.at(-1);
      if (lastBlock?.type === "tool_use") {
        const toolResult = this.handleToolUse(lastBlock.name, lastBlock.input);

        this.messages.push({ role: "assistant", content: responseMessage.content });
        this.messages.push({
          role: "user",
          content: [{ type: "tool_result", tool_use_id: lastBlock.id, content: toolResult }]
        });

        const followUpResponse = await this.generateMessage(this.messages, 2048);

        const followUpBlock = followUpResponse.content.find((block) => block.type === "text");
        if (!followUpBlock) {
          throw new Error("An error occurred: Unexpected response type");
        }
        this.messages.push({ role: "assistant", content: followUpBlock.text });
        return followUpBlock.text;
      }

      const firstBlock = responseMessage.content.find((block) => block.type === "text");
      if (firstBlock) {
        this.messages.push({ role: "assistant", content: firstBlock.text });
        return firstBlock.text;
      }

      throw new Error("An error occurred: Unexpected response type");
    }

    handleToolUse(toolName: string, toolInput: unknown): string {
      if (toolName === "get_quote") {
        // The SDK types tool_use.input as unknown; narrow it to the get_quote schema.
        if (
          toolInput === null ||
          typeof toolInput !== "object" ||
          !("make" in toolInput) ||
          typeof toolInput.make !== "string" ||
          !("model" in toolInput) ||
          typeof toolInput.model !== "string" ||
          !("year" in toolInput) ||
          typeof toolInput.year !== "number" ||
          !("mileage" in toolInput) ||
          typeof toolInput.mileage !== "number" ||
          !("driver_age" in toolInput) ||
          typeof toolInput.driver_age !== "number"
        ) {
          throw new Error("An error occurred: Unexpected tool input");
        }
        const { make, model: vehicleModel, year, mileage, driver_age: driverAge } = toolInput;

        const premium = getQuote(make, vehicleModel, year, mileage, driverAge);
        return `Quote generated: $${premium.toFixed(2)} per month`;
      }

      throw new Error("An unexpected tool was used");
    }
  }
  ```

  ```csharp C#
  using System.Text.Json;
  using Anthropic;
  using Anthropic.Models.Messages;

  // Config.Model, Config.Identity, Config.Tools, and Config.GetQuote mirror
  // the config.py values defined earlier in this guide (shown in Python).
  public class ChatBot
  {
      private readonly AnthropicClient _anthropic = new();

      public List<MessageParam> Messages { get; } = [];

      public async Task<Message> GenerateMessage(List<MessageParam> messages, long maxTokens) =>
          await _anthropic.Messages.Create(
              new MessageCreateParams
              {
                  Model = Config.Model,
                  System = Config.Identity,
                  MaxTokens = maxTokens,
                  Messages = messages,
                  Tools = Config.Tools,
              }
          );

      public async Task<string> ProcessUserInput(string userInput)
      {
          Messages.Add(new UserMessageParam { Content = userInput });

          var responseMessage = await GenerateMessage(Messages, maxTokens: 2048);

          if (responseMessage.Content[^1].TryPickToolUse(out var toolUse))
          {
              var toolResult = HandleToolUse(toolUse.Name, toolUse.Input);

              Messages.Add(new AssistantMessageParam
              {
                  Content = responseMessage.Content
                      .Select(contentBlock => new ContentBlockParam(contentBlock.Json))
                      .ToList(),
              });
              Messages.Add(new UserMessageParam
              {
                  Content = new List<ContentBlockParam>
                  {
                      new ToolResultBlockParam { ToolUseID = toolUse.ID, Content = toolResult },
                  },
              });

              var followUpResponse = await GenerateMessage(Messages, maxTokens: 2048);

              foreach (var block in followUpResponse.Content)
              {
                  if (block.TryPickText(out var followUpText))
                  {
                      Messages.Add(new AssistantMessageParam { Content = followUpText.Text });
                      return followUpText.Text;
                  }
              }

              throw new InvalidOperationException("An error occurred: Unexpected response type");
          }

          foreach (var block in responseMessage.Content)
          {
              if (block.TryPickText(out var textBlock))
              {
                  Messages.Add(new AssistantMessageParam { Content = textBlock.Text });
                  return textBlock.Text;
              }
          }

          throw new InvalidOperationException("An error occurred: Unexpected response type");
      }

      public string HandleToolUse(string funcName, IReadOnlyDictionary<string, JsonElement> funcParams)
      {
          if (funcName == "get_quote")
          {
              var premium = Config.GetQuote(
                  funcParams["make"].GetString()!,
                  funcParams["model"].GetString()!,
                  funcParams["year"].GetInt64(),
                  funcParams["mileage"].GetInt64(),
                  funcParams["driver_age"].GetInt64()
              );
              return $"Quote generated: ${premium:F2} per month";
          }

          throw new ArgumentException("An unexpected tool was used");
      }
  }
  ```

  ```go Go
  import (
  	"context"
  	"encoding/json"
  	"fmt"

  	"github.com/anthropics/anthropic-sdk-go/v2"
  )

  // ChatBot wraps the Anthropic client and the conversation history. The
  // identity, model, tools, and getQuote values it uses mirror the config.py
  // definitions earlier in this guide (shown in Python).
  type ChatBot struct {
  	client   anthropic.Client
  	messages []anthropic.MessageParam
  }

  func NewChatBot() *ChatBot {
  	return &ChatBot{client: anthropic.NewClient()}
  }

  func (bot *ChatBot) GenerateMessage(ctx context.Context, messages []anthropic.MessageParam, maxTokens int64) (*anthropic.Message, error) {
  	return bot.client.Messages.New(ctx, anthropic.MessageNewParams{
  		Model:     model,
  		System:    []anthropic.TextBlockParam{{Text: identity}},
  		MaxTokens: maxTokens,
  		Messages:  messages,
  		Tools:     tools,
  	})
  }

  func (bot *ChatBot) ProcessUserInput(ctx context.Context, userInput string) (string, error) {
  	bot.messages = append(bot.messages, anthropic.NewUserMessage(anthropic.NewTextBlock(userInput)))

  	response, err := bot.GenerateMessage(ctx, bot.messages, 2048)
  	if err != nil {
  		return "", err
  	}

  	lastBlock := response.Content[len(response.Content)-1]
  	if toolUse, ok := lastBlock.AsAny().(anthropic.ToolUseBlock); ok {
  		result, err := bot.HandleToolUse(toolUse.Name, toolUse.Input)
  		if err != nil {
  			return "", err
  		}

  		bot.messages = append(bot.messages,
  			response.ToParam(),
  			anthropic.NewUserMessage(anthropic.NewToolResultBlock(toolUse.ID, result, false)),
  		)

  		followUp, err := bot.GenerateMessage(ctx, bot.messages, 2048)
  		if err != nil {
  			return "", err
  		}

  		for _, block := range followUp.Content {
  			if textBlock, ok := block.AsAny().(anthropic.TextBlock); ok {
  				bot.messages = append(bot.messages, anthropic.NewAssistantMessage(anthropic.NewTextBlock(textBlock.Text)))
  				return textBlock.Text, nil
  			}
  		}
  		return "", fmt.Errorf("an error occurred: unexpected response type")
  	}

  	for _, block := range response.Content {
  		if textBlock, ok := block.AsAny().(anthropic.TextBlock); ok {
  			bot.messages = append(bot.messages, anthropic.NewAssistantMessage(anthropic.NewTextBlock(textBlock.Text)))
  			return textBlock.Text, nil
  		}
  	}

  	return "", fmt.Errorf("an error occurred: unexpected response type")
  }

  func (bot *ChatBot) HandleToolUse(toolName string, toolInput json.RawMessage) (string, error) {
  	if toolName != "get_quote" {
  		return "", fmt.Errorf("an unexpected tool was used: %s", toolName)
  	}

  	var input struct {
  		Make      string `json:"make"`
  		Model     string `json:"model"`
  		Year      int    `json:"year"`
  		Mileage   int    `json:"mileage"`
  		DriverAge int    `json:"driver_age"`
  	}
  	if err := json.Unmarshal(toolInput, &input); err != nil {
  		return "", err
  	}
  	premium := getQuote(input.Make, input.Model, input.Year, input.Mileage, input.DriverAge)
  	return fmt.Sprintf("Quote generated: $%.2f per month", premium), nil
  }
  ```

  ```java Java
  import com.anthropic.client.AnthropicClient;
  import com.anthropic.client.okhttp.AnthropicOkHttpClient;
  import com.anthropic.core.JsonValue;
  import com.anthropic.models.messages.ContentBlock;
  import com.anthropic.models.messages.ContentBlockParam;
  import com.anthropic.models.messages.Message;
  import com.anthropic.models.messages.MessageCreateParams;
  import com.anthropic.models.messages.MessageParam;
  import com.anthropic.models.messages.ToolResultBlockParam;
  import com.anthropic.models.messages.ToolUseBlock;

  // IDENTITY, MODEL, TOOLS, and getQuote mirror the config.py values defined
  // earlier in this guide (shown in Python).
  class ChatBot {
      final AnthropicClient anthropic;
      final List<MessageParam> messages;

      ChatBot() {
          // Reads the API key from the ANTHROPIC_API_KEY environment variable
          this.anthropic = AnthropicOkHttpClient.fromEnv();
          this.messages = new ArrayList<>();
      }

      Message generateMessage(List<MessageParam> messages, long maxTokens) {
          return anthropic.messages().create(MessageCreateParams.builder()
              .model(MODEL)
              .system(IDENTITY)
              .maxTokens(maxTokens)
              .messages(messages)
              .tools(TOOLS)
              .build());
      }

      String processUserInput(String userInput) {
          messages.add(MessageParam.ofUser(userInput));

          Message responseMessage = generateMessage(messages, 2048);

          List<ContentBlock> content = responseMessage.content();
          ContentBlock lastBlock = content.getLast();
          if (lastBlock.isToolUse()) {
              ToolUseBlock toolUse = lastBlock.asToolUse();
              Map<String, JsonValue> toolInput =
                  (Map<String, JsonValue>) toolUse._input().asObject().orElseThrow();
              String result = handleToolUse(toolUse.name(), toolInput);

              messages.add(MessageParam.ofAssistantOfContentBlockParams(
                  content.stream().map(ContentBlock::toParam).toList()));
              messages.add(MessageParam.ofUserOfContentBlockParams(List.of(ContentBlockParam.ofToolResult(
                  ToolResultBlockParam.builder()
                      .toolUseId(toolUse.id())
                      .content(result)
                      .build()))));

              Message followUpResponse = generateMessage(messages, 2048);

              ContentBlock followUpBlock = followUpResponse.content().stream()
                  .filter(ContentBlock::isText)
                  .findFirst()
                  .orElseThrow(() -> new IllegalStateException("An error occurred: Unexpected response type"));
              String responseText = followUpBlock.asText().text();
              messages.add(MessageParam.ofAssistant(responseText));
              return responseText;
          } else {
              ContentBlock textBlock = content.stream()
                  .filter(ContentBlock::isText)
                  .findFirst()
                  .orElseThrow(() -> new IllegalStateException("An error occurred: Unexpected response type"));
              String responseText = textBlock.asText().text();
              messages.add(MessageParam.ofAssistant(responseText));
              return responseText;
          }
      }

      String handleToolUse(String funcName, Map<String, JsonValue> funcParams) {
          return switch (funcName) {
              case "get_quote" -> {
                  double premium = getQuote(
                      funcParams.get("make").asStringOrThrow(),
                      funcParams.get("model").asStringOrThrow(),
                      ((Number) funcParams.get("year").asNumber().orElseThrow()).longValue(),
                      ((Number) funcParams.get("mileage").asNumber().orElseThrow()).longValue(),
                      ((Number) funcParams.get("driver_age").asNumber().orElseThrow()).longValue());
                  yield "Quote generated: $%.2f per month".formatted(premium);
              }
              default -> throw new IllegalArgumentException("An unexpected tool was used");
          };
      }
  }
  ```

  ```php PHP
  use Anthropic\Client;
  use Anthropic\Messages\AssistantMessageParam;
  use Anthropic\Messages\Message;
  use Anthropic\Messages\TextBlock;
  use Anthropic\Messages\ToolResultBlockParam;
  use Anthropic\Messages\ToolUseBlock;
  use Anthropic\Messages\UserMessageParam;

  class ChatBot
  {
      // MODEL, IDENTITY, TOOLS, and get_quote() mirror the config.py values
      // defined earlier in this guide (shown in Python).

      /** @var list<UserMessageParam|AssistantMessageParam> */
      public private(set) array $messages = [];

      public function __construct(
          private readonly Client $anthropic = new Client(),
      ) {}

      /**
       * @param list<UserMessageParam|AssistantMessageParam> $messages
       */
      public function generateMessage(array $messages, int $maxTokens): Message
      {
          return $this->anthropic->messages->create(
              model: MODEL,
              system: IDENTITY,
              maxTokens: $maxTokens,
              messages: $messages,
              tools: TOOLS,
          );
      }

      public function processUserInput(string $userInput): string
      {
          $this->messages[] = UserMessageParam::with(content: $userInput);

          $responseMessage = $this->generateMessage($this->messages, maxTokens: 2048);

          $content = $responseMessage->content;
          $lastBlock = array_last($content);

          if ($lastBlock instanceof ToolUseBlock) {
              $toolResult = $this->handleToolUse($lastBlock->name, $lastBlock->input);

              $this->messages[] = AssistantMessageParam::with(content: $content);
              $this->messages[] = UserMessageParam::with(
                  content: [
                      ToolResultBlockParam::with(toolUseID: $lastBlock->id, content: $toolResult),
                  ],
              );

              $followUpResponse = $this->generateMessage($this->messages, maxTokens: 2048);

              $firstBlock = array_find(
                  $followUpResponse->content,
                  static fn ($block): bool => $block instanceof TextBlock,
              );
              if (!$firstBlock instanceof TextBlock) {
                  throw new \RuntimeException('An error occurred: Unexpected response type');
              }

              $this->messages[] = AssistantMessageParam::with(content: $firstBlock->text);

              return $firstBlock->text;
          }

          $firstBlock = array_find($content, static fn ($block): bool => $block instanceof TextBlock);
          if ($firstBlock instanceof TextBlock) {
              $this->messages[] = AssistantMessageParam::with(content: $firstBlock->text);

              return $firstBlock->text;
          }

          throw new \RuntimeException('An error occurred: Unexpected response type');
      }

      /**
       * @param array<string, mixed> $funcParams
       */
      private function handleToolUse(string $funcName, array $funcParams): string
      {
          if ($funcName === 'get_quote') {
              $premium = get_quote(...$funcParams);

              return sprintf('Quote generated: $%.2f per month', $premium);
          }

          throw new \RuntimeException('An unexpected tool was used');
      }
  }
  ```

  ```ruby Ruby
  # IDENTITY, MODEL, TOOLS, and get_quote mirror the config.py values defined
  # earlier in this guide (shown in Python).
  require "anthropic"

  class ChatBot
    attr_reader :messages

    def initialize
      @anthropic = Anthropic::Client.new
      @messages = []
    end

    def generate_message(messages, max_tokens)
      @anthropic.messages.create(
        model: MODEL,
        system_: IDENTITY,
        max_tokens:,
        messages:,
        tools: TOOLS
      )
    end

    def process_user_input(user_input)
      @messages << {role: "user", content: user_input}

      response_message = generate_message(@messages, 2048)

      case response_message.content
      in [*, Anthropic::ToolUseBlock => tool_use]
        result = handle_tool_use(tool_use.name, tool_use.input)
        @messages << {role: "assistant", content: response_message.content}
        @messages << {
          role: "user",
          content: [{type: "tool_result", tool_use_id: tool_use.id, content: result}]
        }

        follow_up_response = generate_message(@messages, 2048)

        case follow_up_response.content
        in [*, Anthropic::TextBlock => text_block, *]
          @messages << {role: "assistant", content: text_block.text}
          text_block.text
        else
          raise "An error occurred: Unexpected response type"
        end
      in [*, Anthropic::TextBlock => text_block, *]
        @messages << {role: "assistant", content: text_block.text}
        text_block.text
      else
        raise "An error occurred: Unexpected response type"
      end
    end

    def handle_tool_use(tool_name, tool_input)
      raise "An unexpected tool was used" unless tool_name == "get_quote"

      premium = get_quote(**tool_input)
      format("Quote generated: $%.2f per month", premium)
    end
  end
  ```

  ```rust Rust
  use anthropic::{
      Client,
      types::messages::{
          Message, MessageCreateParams, MessageParam, Model, StopReason, Tool, ToolResultBlockParam,
          ToolUseBlock,
      },
  };

  // ChatBot wraps the Anthropic client and the conversation history. The
  // IDENTITY, MODEL, tools, and get_quote items it uses mirror the config.py
  // definitions earlier in this guide (shown in Python).
  struct ChatBot {
      client: Client,
      messages: Vec<MessageParam>,
  }

  impl ChatBot {
      fn new() -> anyhow::Result<Self> {
          Ok(Self {
              client: Client::from_env()?,
              messages: Vec::new(),
          })
      }

      async fn generate_message(&self, max_tokens: i64) -> anyhow::Result<Message> {
          let params = MessageCreateParams::builder()
              .model(MODEL)
              .max_tokens(max_tokens)
              .messages(self.messages.clone())
              .system(IDENTITY)
              .tools(tools())
              .build();
          Ok(self.client.messages().create(params).await?)
      }

      async fn process_user_input(&mut self, user_input: &str) -> anyhow::Result<String> {
          self.messages.push(MessageParam::user(user_input));
          let mut response = self.generate_message(2048).await?;

          if response.stop_reason == Some(StopReason::ToolUse) {
              let results = response
                  .tool_uses()
                  .map(Self::handle_tool_use)
                  .collect::<anyhow::Result<Vec<_>>>()?;
              self.messages.push(response.into());
              self.messages.push(MessageParam::user(results));
              response = self.generate_message(2048).await?;
          }

          let response_text = response.text();
          anyhow::ensure!(
              !response_text.is_empty(),
              "An error occurred: Unexpected response type"
          );
          self.messages.push(MessageParam::assistant(&response_text));
          Ok(response_text)
      }

      fn handle_tool_use(call: &ToolUseBlock) -> anyhow::Result<ToolResultBlockParam> {
          anyhow::ensure!(call.name == "get_quote", "An unexpected tool was used");

          let premium = get_quote(call.parse_input()?);
          Ok(call.result(format!("Quote generated: ${premium:.2} per month")))
      }
  }
  ```
</CodeGroup>

### Build your user interface

Test deploying this code with Streamlit using a main function. This `main()` function sets up a Streamlit-based chat interface. Streamlit is a Python framework, so this part of the walkthrough is shown in Python only; the ChatBot class shown earlier is the piece you can port to any language.

Do this in a file called `app.py`:

```python
import streamlit as st
from chatbot import ChatBot
from config import TASK_SPECIFIC_INSTRUCTIONS


def main():
    st.title("Chat with Eva, Acme Insurance Company's Assistant🤖")

    if "messages" not in st.session_state:
        st.session_state.messages = [
            {"role": "user", "content": TASK_SPECIFIC_INSTRUCTIONS},
            {"role": "assistant", "content": "Understood"},
        ]

    chatbot = ChatBot(st.session_state)

    # Display user and assistant messages skipping the first two
    for message in st.session_state.messages[2:]:
        # ignore tool use blocks
        if isinstance(message["content"], str):
            with st.chat_message(message["role"]):
                st.markdown(message["content"])

    if user_msg := st.chat_input("Type your message here..."):
        st.chat_message("user").markdown(user_msg)

        with st.chat_message("assistant"):
            with st.spinner("Eva is thinking..."):
                response_placeholder = st.empty()
                full_response = chatbot.process_user_input(user_msg)
                response_placeholder.markdown(full_response)


if __name__ == "__main__":
    main()
```

Run the program with:

```bash
streamlit run app.py
```

### Evaluate your prompts

Prompting often requires testing and optimization for it to be production ready. To determine the readiness of your solution, evaluate the chatbot performance using a systematic process combining quantitative and qualitative methods. Creating a [strong empirical evaluation](https://platform.claude.com/docs/en/test-and-evaluate/develop-tests#build-evaluations) based on your defined success criteria will allow you to optimize your prompts.

### Improve performance

In complex scenarios, it might be helpful to consider additional strategies to improve performance beyond standard [prompt engineering techniques](https://platform.claude.com/docs/en/build-with-claude/prompt-engineering/overview) and [guardrail implementation strategies](https://platform.claude.com/docs/en/test-and-evaluate/strengthen-guardrails/reduce-hallucinations). Here are some common scenarios:

#### Reduce long context latency with RAG

When dealing with large amounts of static and dynamic context, including all information in the prompt can lead to high costs, slower response times, and reaching context window limits. In this scenario, implementing Retrieval Augmented Generation (RAG) techniques can improve performance and efficiency.

You can create a more scalable and responsive system by converting information into vector representations with [embedding models](https://platform.claude.com/docs/en/build-with-claude/embeddings), such as those from Voyage AI by MongoDB. This approach allows for dynamic retrieval of relevant information based on the current query, rather than including all possible context in every prompt.

Implementing RAG for support use cases has been shown to increase accuracy, reduce response times, and reduce API costs in systems with extensive context requirements. See the [RAG recipe](https://platform.claude.com/cookbook/capabilities-retrieval-augmented-generation-guide) for a worked example.

#### Integrate real-time data with tool use

When dealing with queries that require real-time information, such as account balances or policy details, embedding-based RAG approaches are not sufficient. Instead, tool use can enhance your chatbot’s ability to provide accurate, real-time responses. For example, you can use tool use to look up customer information, retrieve order details, and cancel orders on behalf of the customer.

This approach, outlined in the [tool use: customer service agent recipe](https://platform.claude.com/cookbook/tool-use-customer-service-agent), lets you integrate live data into Claude’s responses and provide a more personalized and efficient customer experience.

#### Strengthen input and output guardrails

When deploying a chatbot, especially in customer service scenarios, it’s important to prevent risks associated with misuse, out-of-scope queries, and inappropriate responses. Although Claude is inherently resilient to such scenarios, here are additional steps to strengthen your chatbot guardrails:

* [Reduce hallucination](https://platform.claude.com/docs/en/test-and-evaluate/strengthen-guardrails/reduce-hallucinations): Implement fact-checking mechanisms and [citations](https://platform.claude.com/cookbook/misc-using-citations) to ground responses in provided information.
* Cross-check information: Verify that the agent’s responses align with your company’s policies and known facts.
* Avoid contractual commitments: Ensure the agent doesn’t make promises or enter into agreements it’s not authorized to make.
* [Mitigate jailbreaks](https://platform.claude.com/docs/en/test-and-evaluate/strengthen-guardrails/mitigate-jailbreaks): Use methods such as harmlessness screens and input validation to prevent users from exploiting model vulnerabilities to generate inappropriate content.
* Avoid mentioning competitors: Implement a competitor mention filter to maintain brand focus and not mention any competitor’s products or services.
* [Increase output consistency](https://platform.claude.com/docs/en/test-and-evaluate/strengthen-guardrails/increase-consistency): Prevent Claude from changing style or going out of character, even during long, complex interactions.
* Remove personally identifiable information (PII): Unless explicitly required and authorized, strip out any PII from responses.

#### Reduce perceived response time with streaming

When dealing with potentially lengthy responses, implementing streaming can improve user engagement and satisfaction. In this scenario, users receive the answer progressively instead of waiting for the entire response to be generated.

Here is how to implement streaming:

1. Use the [Anthropic Streaming API](https://platform.claude.com/docs/en/build-with-claude/streaming) to support streaming responses.
2. Set up your front end to handle incoming chunks of text.
3. Display each chunk as it arrives, simulating real-time typing.
4. Implement a mechanism to save the full response, allowing users to view it if they navigate away and return.

In some cases, streaming makes it possible to use more advanced models with higher base latencies, as the progressive display mitigates the impact of longer processing times.

#### Scale your chatbot

As the complexity of your chatbot grows, your application architecture can evolve to match. Before you add further layers to your architecture, consider the following less exhaustive options:

* Ensure that you are making the most out of your prompts and optimizing through prompt engineering. Use the [prompt engineering guides](https://platform.claude.com/docs/en/build-with-claude/prompt-engineering/overview) to write the most effective prompts.
* Add additional [tools](https://platform.claude.com/docs/en/agents-and-tools/tool-use/overview) to the prompt (which can include [prompt chains](https://platform.claude.com/docs/en/build-with-claude/prompt-engineering/claude-prompting-best-practices#chain-complex-prompts)) and see if you can achieve the functionality required.

If your chatbot handles incredibly varied tasks, you might want to consider adding a [separate intent classifier](https://platform.claude.com/cookbook/capabilities-classification-guide) to route the initial customer query. For the existing application, this would involve creating a decision tree that would route customer queries through the classifier and then to specialized conversations (with their own set of tools and system prompts). Note that this method requires an additional call to Claude that can increase latency.

### Integrate Claude into your support workflow

Although these examples have focused on Python functions callable within a Streamlit environment, deploying Claude for a real-time support chatbot requires an API service.

Here’s how you can approach this:

1. Create an API wrapper: Develop a simple API wrapper around your classification function. For example, you can use Flask or FastAPI to wrap your code into an HTTP service. Your HTTP service could accept the user input and return the Assistant response in its entirety. Thus, your service could have the following characteristics:

   * Server-Sent Events (SSE): SSE allows for real-time streaming of responses from the server to the client. This provides a smooth, interactive experience when working with LLMs.
   * Caching: Implementing caching can improve response times and reduce unnecessary API calls.
   * Context retention: Maintaining context when a user navigates away and returns is important for continuity in conversations.

2. Build a web interface: Implement a user-friendly web UI for interacting with the Claude-powered agent.

## Next steps

<CardGroup cols={2}>
  <Card title="Tool use" icon="wrench" href="https://platform.claude.com/docs/en/agents-and-tools/tool-use/overview">
    Give Claude access to your APIs so it can take action on behalf of customers.
  </Card>

  <Card title="Develop tests" icon="check" href="https://platform.claude.com/docs/en/test-and-evaluate/develop-tests">
    Build evaluations to measure your support agent against the success criteria you defined.
  </Card>

  <Card title="Streaming" icon="bolt" href="https://platform.claude.com/docs/en/build-with-claude/streaming">
    Stream responses so customers see answers as they generate.
  </Card>

  <Card title="Prompt engineering" icon="lightbulb" href="https://platform.claude.com/docs/en/build-with-claude/prompt-engineering/overview">
    Refine your system prompt and examples for better task performance.
  </Card>
</CardGroup>