---
title: Legal summarization
url: https://platform.claude.com/docs/en/about-claude/use-case-guides/legal-summarization
description: This guide walks through how to use Claude's advanced natural language processing capabilities to efficiently summarize legal documents, extracting key information and expediting legal research. With Claude, you can streamline the review of contracts, litigation prep, and regulatory work, saving time and ensuring accuracy in your legal processes.
---

> Visit the [summarization recipe](https://platform.claude.com/cookbook/capabilities-summarization-guide) in the Claude Cookbook to see an example legal summarization implementation using Claude.

## Before building with Claude

### Decide whether to use Claude for legal summarization

Here are some key indicators that you should employ an LLM such as Claude to summarize legal documents:

<AccordionGroup>
  <Accordion title="You want to review a high volume of documents efficiently and affordably">
    Large-scale document review can be time-consuming and expensive when done manually. Claude can process and summarize vast amounts of legal documents rapidly, significantly reducing the time and cost associated with document review. This capability is particularly valuable for tasks such as due diligence, contract analysis, or litigation discovery, where efficiency is crucial.
  </Accordion>

  <Accordion title="You need automated extraction of key metadata">
    Claude can efficiently extract and categorize important metadata from legal documents, such as parties involved, dates, contract terms, or specific clauses. This automated extraction can help organize information, making it easier to search, analyze, and manage large document sets. It’s especially useful for contract management, compliance checks, or creating searchable databases of legal information.
  </Accordion>

  <Accordion title="You want to generate clear, concise, and standardized summaries">
    Claude can generate structured summaries that follow predetermined formats, making it easier for legal professionals to quickly grasp the key points of various documents. These standardized summaries can improve readability, facilitate comparison between documents, and enhance overall comprehension, especially when dealing with complex legal language or technical jargon.
  </Accordion>

  <Accordion title="You need precise citations for your summaries">
    When creating legal summaries, proper attribution and citation are crucial to ensure credibility and compliance with legal standards. Claude can be prompted to include accurate citations for all referenced legal points, making it easier for legal professionals to review and verify the summarized information.
  </Accordion>

  <Accordion title="You want to streamline and expedite your legal research process">
    Claude can help with legal research by quickly analyzing large volumes of case law, statutes, and legal commentary. It can identify relevant precedents, extract key legal principles, and summarize complex legal arguments. This capability can significantly speed up the research process, allowing legal professionals to focus on higher-level analysis and strategy development.
  </Accordion>
</AccordionGroup>

### Determine the details you want the summarization to extract

There is no single correct summary for any given document. Without clear direction, it can be difficult for Claude to determine which details to include. To achieve optimal results, identify the specific information you want to include in the summary.

For instance, when summarizing a sublease agreement, you might want to extract the following key points:

<CodeGroup exclude="shell">
  ```python Python
  details_to_extract = [
      "Parties involved (sublessor, sublessee, and original lessor)",
      "Property details (address, description, and permitted use)",
      "Term and rent (start date, end date, monthly rent, and security deposit)",
      "Responsibilities (utilities, maintenance, and repairs)",
      "Consent and notices (landlord's consent, and notice requirements)",
      "Special provisions (furniture, parking, and subletting restrictions)",
  ]
  ```

  ```typescript TypeScript
  const detailsToExtract = [
    "Parties involved (sublessor, sublessee, and original lessor)",
    "Property details (address, description, and permitted use)",
    "Term and rent (start date, end date, monthly rent, and security deposit)",
    "Responsibilities (utilities, maintenance, and repairs)",
    "Consent and notices (landlord's consent, and notice requirements)",
    "Special provisions (furniture, parking, and subletting restrictions)"
  ];
  ```

  ```csharp C#
  List<string> detailsToExtract =
  [
      "Parties involved (sublessor, sublessee, and original lessor)",
      "Property details (address, description, and permitted use)",
      "Term and rent (start date, end date, monthly rent, and security deposit)",
      "Responsibilities (utilities, maintenance, and repairs)",
      "Consent and notices (landlord's consent, and notice requirements)",
      "Special provisions (furniture, parking, and subletting restrictions)",
  ];
  ```

  ```go Go
  var detailsToExtract = []string{
  	"Parties involved (sublessor, sublessee, and original lessor)",
  	"Property details (address, description, and permitted use)",
  	"Term and rent (start date, end date, monthly rent, and security deposit)",
  	"Responsibilities (utilities, maintenance, and repairs)",
  	"Consent and notices (landlord's consent, and notice requirements)",
  	"Special provisions (furniture, parking, and subletting restrictions)",
  }
  ```

  ```java Java
  List<String> detailsToExtract = List.of(
      "Parties involved (sublessor, sublessee, and original lessor)",
      "Property details (address, description, and permitted use)",
      "Term and rent (start date, end date, monthly rent, and security deposit)",
      "Responsibilities (utilities, maintenance, and repairs)",
      "Consent and notices (landlord's consent, and notice requirements)",
      "Special provisions (furniture, parking, and subletting restrictions)");
  ```

  ```php PHP
  $detailsToExtract = [
      'Parties involved (sublessor, sublessee, and original lessor)',
      'Property details (address, description, and permitted use)',
      'Term and rent (start date, end date, monthly rent, and security deposit)',
      'Responsibilities (utilities, maintenance, and repairs)',
      "Consent and notices (landlord's consent, and notice requirements)",
      'Special provisions (furniture, parking, and subletting restrictions)',
  ];
  ```

  ```ruby Ruby
  details_to_extract = [
    "Parties involved (sublessor, sublessee, and original lessor)",
    "Property details (address, description, and permitted use)",
    "Term and rent (start date, end date, monthly rent, and security deposit)",
    "Responsibilities (utilities, maintenance, and repairs)",
    "Consent and notices (landlord's consent, and notice requirements)",
    "Special provisions (furniture, parking, and subletting restrictions)"
  ]
  ```

  ```rust Rust
  let details_to_extract = [
      "Parties involved (sublessor, sublessee, and original lessor)",
      "Property details (address, description, and permitted use)",
      "Term and rent (start date, end date, monthly rent, and security deposit)",
      "Responsibilities (utilities, maintenance, and repairs)",
      "Consent and notices (landlord's consent, and notice requirements)",
      "Special provisions (furniture, parking, and subletting restrictions)",
  ];
  ```
</CodeGroup>

### Establish success criteria

Evaluating the quality of summaries is a notoriously challenging task. Unlike many other natural language processing tasks, evaluation of summaries often lacks clear-cut, objective metrics. The process can be highly subjective, with different readers valuing different aspects of a summary. Here are criteria you might want to consider when assessing how well Claude performs legal summarization.

<AccordionGroup>
  <Accordion title="Factual correctness">
    The summary should accurately represent the facts, legal concepts, and key points in the document.
  </Accordion>

  <Accordion title="Legal precision">
    Terminology and references to statutes, case law, or regulations must be correct and aligned with legal standards.
  </Accordion>

  <Accordion title="Conciseness">
    The summary should condense the legal document to its essential points without losing important details.
  </Accordion>

  <Accordion title="Consistency">
    If summarizing multiple documents, the LLM should maintain a consistent structure and approach to each summary.
  </Accordion>

  <Accordion title="Readability">
    The text should be clear and easy to understand. If the audience is not legal experts, the summarization should not include legal jargon that could confuse the audience.
  </Accordion>

  <Accordion title="Bias and fairness">
    The summary should present an unbiased and fair depiction of the legal arguments and positions.
  </Accordion>
</AccordionGroup>

See the guide on [establishing success criteria](https://platform.claude.com/docs/en/test-and-evaluate/develop-tests) for more information.

***

## How to summarize legal documents using Claude

### Select the right Claude model

Legal summaries must be accurate, so start with Claude Opus 5.6. If the size or number of your documents makes cost a concern, try a smaller model such as Claude Haiku 5.5.

The following table estimates the cost to summarize 1,000 sublease agreements of 300,000 characters each. For Claude Opus 5.6, use the Claude Opus 5.5 column as a guide. The prices are the same, but token counts can differ.

| Estimate | Claude Opus 5.5 | Claude Haiku 5.5 |
| ----- | ----- | ----- |
| Input tokens per agreement | 108,000 | 108,000 |
| Output tokens per summary, including thinking | 6,200 | 3,100 |
| Price per million input tokens | $4.00 USD | $0.50 USD |
| Price per million output tokens | $20.00 USD | $2.50 USD |
| Input cost for 1,000 agreements | $432.00 USD | $54.00 USD |
| Output cost for 1,000 summaries | $124.00 USD | $7.75 USD |
| **Total cost** | **$556.00 USD** | **$61.75 USD** |

The token counts are based on running the example in the [Build a strong prompt](https://platform.claude.com/docs/en/about-claude/use-case-guides/legal-summarization#build-a-strong-prompt) section on this guide’s sample agreement. On both models in the table, that request used about 105,000 input tokens, or about 1 token per 2.8 characters. The table applies that rate to 300,000 characters.

The Claude Haiku 5.5 estimate uses its [long-prompt prices](https://platform.claude.com/docs/en/about-claude/pricing#long-context-pricing), because each prompt is over 100,000 tokens. At or under that length, you pay $0.10 USD per million input tokens and $0.50 USD per million output tokens. To see which prices apply to a document, use [token counting](https://platform.claude.com/docs/en/build-with-claude/token-counting) with the `claude-haiku-5-5` model.

Output length varies by document and from run to run, so your cost might differ. To estimate it, summarize a few of your own documents. Multiply each response’s token counts by the model’s rates in [Pricing](https://platform.claude.com/docs/en/about-claude/pricing). Then, scale the average cost to your number of documents.

### Transform documents into a format that Claude can process

Before you start summarizing documents, you need to prepare your data. This involves extracting text from PDFs, cleaning the text, and ensuring it’s ready to be processed by Claude.

Here is a demonstration of this process on a sample PDF:

<CodeGroup exclude="shell">
  <CodeGroupItem language="cURL">
    Extract the text from the PDF in code.
  </CodeGroupItem>

  <CodeGroupItem language="CLI">
    Extract the text from the PDF in code.
  </CodeGroupItem>

  ```python Python
  from io import BytesIO
  import re

  import pypdf
  import requests


  def get_llm_text(pdf_file):
      reader = pypdf.PdfReader(pdf_file)
      text = "\n".join([page.extract_text() for page in reader.pages])

      # Remove page numbers
      text = re.sub(r"\n\s*\d+\s*\n", "\n", text)

      # Remove extra whitespace
      text = re.sub(r"\s+", " ", text)

      return text


  # Create the full URL from the GitHub repository
  url = "https://raw.githubusercontent.com/anthropics/claude-cookbooks/main/capabilities/summarization/data/Sample Sublease Agreement.pdf"
  url = url.replace(" ", "%20")

  # Download the PDF file into memory
  response = requests.get(url)

  # Load the PDF from memory
  pdf_file = BytesIO(response.content)

  document_text = get_llm_text(pdf_file)
  print(document_text[:50000])
  ```

  ```typescript TypeScript
  import { PDFParse } from "pdf-parse";

  async function getLlmText(pdfData: Uint8Array): Promise<string> {
    const parser = new PDFParse({ data: pdfData });
    const result = await parser.getText();
    await parser.destroy();
    let text = result.pages.map((page) => page.text).join("\n");

    // Remove page numbers
    text = text.replace(/\n\s*\d+\s*\n/g, "\n");

    // Remove extra whitespace
    text = text.replace(/\s+/g, " ");

    return text;
  }

  // Download the sample sublease agreement from the Claude Cookbook's summarization recipe
  const response = await fetch(
    "https://raw.githubusercontent.com/anthropics/claude-cookbooks/main/capabilities/summarization/data/Sample%20Sublease%20Agreement.pdf"
  );
  const pdfData = new Uint8Array(await response.arrayBuffer());

  const documentText = await getLlmText(pdfData);
  console.log(documentText.slice(0, 50000));
  ```

  ```csharp C#
  using System.Text.RegularExpressions;
  using UglyToad.PdfPig;
  using UglyToad.PdfPig.DocumentLayoutAnalysis.TextExtractor;

  string GetLlmText(byte[] pdfData)
  {
      using var document = PdfDocument.Open(pdfData);
      var text = string.Join("\n", document.GetPages().Select(page => ContentOrderTextExtractor.GetText(page)));

      // Remove page numbers
      text = Regex.Replace(text, @"\n\s*\d+\s*\n", "\n");

      // Remove extra whitespace
      text = Regex.Replace(text, @"\s+", " ");

      return text;
  }

  // Download the sample sublease agreement from the Claude Cookbook's summarization recipe
  using var httpClient = new HttpClient();
  var pdfData = await httpClient.GetByteArrayAsync(
      "https://raw.githubusercontent.com/anthropics/claude-cookbooks/main/capabilities/summarization/data/Sample%20Sublease%20Agreement.pdf"
  );

  var documentText = GetLlmText(pdfData);
  Console.WriteLine(documentText[..Math.Min(50000, documentText.Length)]);
  ```

  ```go Go
  import (
  	"bytes"
  	"io"
  	"net/http"
  	"regexp"

  	"github.com/ledongthuc/pdf"
  )

  // The text of the sample sublease agreement
  var documentText string

  func getLLMText(pdfData []byte) (string, error) {
  	reader, err := pdf.NewReader(bytes.NewReader(pdfData), int64(len(pdfData)))
  	if err != nil {
  		return "", err
  	}

  	var pages []string
  	for pageIndex := 1; pageIndex <= reader.NumPage(); pageIndex++ {
  		pageText, err := reader.Page(pageIndex).GetPlainText(nil)
  		if err != nil {
  			return "", err
  		}
  		pages = append(pages, pageText)
  	}
  	text := strings.Join(pages, "\n")

  	// Remove page numbers
  	text = regexp.MustCompile(`\n\s*\d+\s*\n`).ReplaceAllString(text, "\n")

  	// Remove extra whitespace
  	text = regexp.MustCompile(`\s+`).ReplaceAllString(text, " ")

  	return text, nil
  }

  // extractDocumentText downloads the sample sublease agreement and extracts its text.
  func extractDocumentText() {
  	// Download the sample sublease agreement from the Claude Cookbook's summarization recipe
  	response, err := http.Get("https://raw.githubusercontent.com/anthropics/claude-cookbooks/main/capabilities/summarization/data/Sample%20Sublease%20Agreement.pdf")
  	if err != nil {
  		log.Fatal(err)
  	}
  	defer response.Body.Close()

  	pdfData, err := io.ReadAll(response.Body)
  	if err != nil {
  		log.Fatal(err)
  	}

  	documentText, err = getLLMText(pdfData)
  	if err != nil {
  		log.Fatal(err)
  	}
  	fmt.Println(documentText[:min(50000, len(documentText))])
  }
  ```

  ```java Java
  import java.io.IOException;
  import java.net.URI;
  import java.net.http.HttpClient;
  import java.net.http.HttpRequest;
  import java.net.http.HttpResponse;
  import org.apache.pdfbox.Loader;
  import org.apache.pdfbox.pdmodel.PDDocument;
  import org.apache.pdfbox.text.PDFTextStripper;

  // The text of the sample sublease agreement
  String documentText;

  String getLlmText(byte[] pdfData) throws IOException {
      try (PDDocument document = Loader.loadPDF(pdfData)) {
          String text = new PDFTextStripper().getText(document);

          // Remove page numbers
          text = text.replaceAll("\\n\\s*\\d+\\s*\\n", "\n");

          // Remove extra whitespace
          return text.replaceAll("\\s+", " ");
      }
  }

  void extractDocumentText() throws IOException, InterruptedException {
      // Download the sample sublease agreement from the Claude Cookbook's summarization recipe
      HttpRequest request = HttpRequest.newBuilder(URI.create(
              "https://raw.githubusercontent.com/anthropics/claude-cookbooks/main/capabilities/summarization/data/Sample%20Sublease%20Agreement.pdf"))
          .build();
      byte[] pdfData;
      try (HttpClient httpClient = HttpClient.newHttpClient()) {
          pdfData = httpClient.send(request, HttpResponse.BodyHandlers.ofByteArray()).body();
      }

      documentText = getLlmText(pdfData);
      IO.println(documentText.substring(0, Math.min(50000, documentText.length())));
  }
  ```

  ```php PHP
  use Smalot\PdfParser\Parser;

  $getLlmText = function (string $pdfData): string {
      $document = (new Parser())->parseContent($pdfData);
      $text = implode("\n", array_map(fn ($page) => $page->getText(), $document->getPages()));

      // Remove page numbers
      $text = preg_replace('/\n\s*\d+\s*\n/', "\n", $text);

      // Remove extra whitespace
      return preg_replace('/\s+/', ' ', $text);
  };

  // Download the sample sublease agreement from the Claude Cookbook's summarization recipe
  $pdfData = file_get_contents(
      'https://raw.githubusercontent.com/anthropics/claude-cookbooks/main/capabilities/summarization/data/Sample%20Sublease%20Agreement.pdf'
  );

  $documentText = $getLlmText($pdfData);
  echo substr($documentText, 0, 50000) . "\n";
  ```

  ```ruby Ruby
  require "net/http"
  require "pdf-reader"
  require "stringio"

  def get_llm_text(pdf_data)
    reader = PDF::Reader.new(StringIO.new(pdf_data))
    text = reader.pages.map(&:text).join("\n")

    # Remove page numbers
    text = text.gsub(/\n\s*\d+\s*\n/, "\n")

    # Remove extra whitespace
    text.gsub(/\s+/, " ")
  end

  # Download the sample sublease agreement from the Claude Cookbook's summarization recipe
  pdf_data = Net::HTTP.get(
    URI("https://raw.githubusercontent.com/anthropics/claude-cookbooks/main/capabilities/summarization/data/Sample%20Sublease%20Agreement.pdf")
  )

  document_text = get_llm_text(pdf_data)
  puts document_text[0, 50_000]
  ```

  ```rust Rust
  use regex::Regex;

  fn get_llm_text(pdf_data: &[u8]) -> anyhow::Result<String> {
      let text = pdf_extract::extract_text_from_mem(pdf_data)?;

      // Remove page numbers
      let text = Regex::new(r"\n\s*\d+\s*\n")?.replace_all(&text, "\n");

      // Remove extra whitespace
      let text = Regex::new(r"\s+")?.replace_all(&text, " ");

      Ok(text.into_owned())
  }

  async fn download_document() -> anyhow::Result<String> {
      // Download the PDF file into memory
      let url = "https://raw.githubusercontent.com/anthropics/claude-cookbooks/main/capabilities/summarization/data/Sample%20Sublease%20Agreement.pdf";
      let pdf_data = reqwest::get(url).await?.bytes().await?;

      let document_text = get_llm_text(&pdf_data)?;
      println!("{document_text:.50000}");
      Ok(document_text)
  }
  ```
</CodeGroup>

In this example, you first download a PDF of a sample sublease agreement used in the Claude Cookbook’s [summarization recipe](https://platform.claude.com/cookbook/capabilities-summarization-guide). This agreement was sourced from a publicly available sublease agreement from the [sec.gov website](https://www.sec.gov/Archives/edgar/data/1045425/000119312507044370/dex1032.htm).

The example uses the `pypdf` (typescript: `pdf-parse`; csharp: `PdfPig`; go: `github.com/ledongthuc/pdf`; java: `org.apache.pdfbox:pdfbox`; php: `smalot/pdfparser`; ruby: `pdf-reader`; rust: `pdf-extract`) library to extract the contents of the PDF and convert it to text. The example then cleans the text by removing page numbers and extra whitespace.

### Build a strong prompt

Claude can adapt to various summarization styles. You can change the details of the prompt to guide Claude to be more or less verbose, include more or less technical terminology, or provide a higher- or lower-level summary of the context at hand.

Here’s an example of how to create a prompt that ensures the generated summaries follow a consistent structure when analyzing sublease agreements:

<CodeGroup exclude="shell">
  <CodeGroupItem language="cURL">
    This workflow needs more logic than a single shell command. Use the Anthropic SDK to run it.
  </CodeGroupItem>

  <CodeGroupItem language="CLI">
    This workflow needs more logic than a single shell command. Use the Anthropic SDK to run it.
  </CodeGroupItem>

  ```python Python
  # Initialize the Anthropic client
  client = anthropic.Anthropic()


  def summarize_document(
      text, details_to_extract, model="claude-opus-5-6", max_tokens=16000
  ):
      # Format the details to extract to be placed within the prompt's context
      details_to_extract_str = "\n".join(details_to_extract)

      # Prompt the model to summarize the sublease agreement
      prompt = f"""Summarize the following sublease agreement. Focus on these key aspects:

      {details_to_extract_str}

      Provide the summary in bullet points nested within the XML header for each section. For example:

      <parties involved>
      - Sublessor: [Name]
      // Add more details as needed
      </parties involved>

      If any information is not explicitly stated in the document, note it as "Not specified". Do not preamble.

      Sublease agreement text:
      {text}
      """

      response = client.messages.create(
          model=model,
          max_tokens=max_tokens,
          system="You are a legal analyst specializing in real estate law, known for highly accurate and detailed summaries of sublease agreements.",
          messages=[
              {"role": "user", "content": prompt},
          ],
      )

      return next(block.text for block in response.content if block.type == "text")


  sublease_summary = summarize_document(document_text, details_to_extract)
  print(sublease_summary)
  ```

  ```typescript TypeScript
  // Initialize the Anthropic client
  const client = new Anthropic();

  async function summarizeDocument(
    text: string,
    detailsToExtract: string[],
    model: Anthropic.Model = "claude-opus-5-6",
    maxTokens = 16000
  ): Promise<string> {
    // Format the details to extract to be placed within the prompt's context
    const detailsToExtractStr = detailsToExtract.join("\n");

    // Prompt the model to summarize the sublease agreement
    const prompt = `Summarize the following sublease agreement. Focus on these key aspects:

      ${detailsToExtractStr}

      Provide the summary in bullet points nested within the XML header for each section. For example:

      <parties involved>
      - Sublessor: [Name]
      // Add more details as needed
      </parties involved>

      If any information is not explicitly stated in the document, note it as "Not specified". Do not preamble.

      Sublease agreement text:
      ${text}
      `;

    const response = await client.messages.create({
      model,
      max_tokens: maxTokens,
      system:
        "You are a legal analyst specializing in real estate law, known for highly accurate and detailed summaries of sublease agreements.",
      messages: [{ role: "user", content: prompt }]
    });

    const textBlock = response.content.find((block) => block.type === "text");
    if (!textBlock) {
      throw new Error("Expected a text block in the response");
    }
    return textBlock.text;
  }

  const subleaseSummary = await summarizeDocument(documentText, detailsToExtract);
  console.log(subleaseSummary);
  ```

  ```csharp C#
  // Initialize the Anthropic client
  var client = new AnthropicClient();

  async Task<string> SummarizeDocument(
      string text,
      IReadOnlyList<string> detailsToExtract,
      Model model = Model.ClaudeOpus5_6,
      long maxTokens = 16000
  )
  {
      // Format the details to extract to be placed within the prompt's context
      var detailsToExtractStr = string.Join("\n", detailsToExtract);

      // Prompt the model to summarize the sublease agreement
      var prompt = $"""
          Summarize the following sublease agreement. Focus on these key aspects:

              {detailsToExtractStr}

              Provide the summary in bullet points nested within the XML header for each section. For example:

              <parties involved>
              - Sublessor: [Name]
              // Add more details as needed
              </parties involved>

              If any information is not explicitly stated in the document, note it as "Not specified". Do not preamble.

              Sublease agreement text:
              {text}
          """;

      var response = await client.Messages.Create(
          new()
          {
              Model = model,
              MaxTokens = maxTokens,
              System = "You are a legal analyst specializing in real estate law, known for highly accurate and detailed summaries of sublease agreements.",
              Messages = [new UserMessageParam { Content = prompt }],
          }
      );

      foreach (var block in response.Content)
      {
          if (block.TryPickText(out var textBlock))
          {
              return textBlock.Text;
          }
      }
      throw new InvalidOperationException("Expected a text block in the response.");
  }

  var subleaseSummary = await SummarizeDocument(documentText, detailsToExtract);
  Console.WriteLine(subleaseSummary);
  ```

  ```go Go
  // Initialize the Anthropic client
  var client = anthropic.NewClient()

  func summarizeDocument(text string, detailsToExtract []string, model anthropic.Model, maxTokens int64) string {
  	// Format the details to extract to be placed within the prompt's context
  	detailsToExtractStr := strings.Join(detailsToExtract, "\n")

  	// Prompt the model to summarize the sublease agreement
  	prompt := fmt.Sprintf(`Summarize the following sublease agreement. Focus on these key aspects:

      %s

      Provide the summary in bullet points nested within the XML header for each section. For example:

      <parties involved>
      - Sublessor: [Name]
      // Add more details as needed
      </parties involved>

      If any information is not explicitly stated in the document, note it as "Not specified". Do not preamble.

      Sublease agreement text:
      %s
      `, detailsToExtractStr, text)

  	response, err := client.Messages.New(context.Background(), anthropic.MessageNewParams{
  		Model:     model,
  		MaxTokens: maxTokens,
  		System: []anthropic.TextBlockParam{
  			{Text: "You are a legal analyst specializing in real estate law, known for highly accurate and detailed summaries of sublease agreements."},
  		},
  		Messages: []anthropic.MessageParam{
  			anthropic.NewUserMessage(anthropic.NewTextBlock(prompt)),
  		},
  	})
  	if err != nil {
  		log.Fatal(err)
  	}

  	for _, block := range response.Content {
  		if textBlock, ok := block.AsAny().(anthropic.TextBlock); ok {
  			return textBlock.Text
  		}
  	}
  	panic("expected a text block in the response")
  }

  // printSubleaseSummary summarizes the sublease agreement and prints the summary.
  func printSubleaseSummary() {
  	subleaseSummary := summarizeDocument(documentText, detailsToExtract, anthropic.ModelClaudeOpus5_6, 16000)
  	fmt.Println(subleaseSummary)
  }
  ```

  ```java Java
  // Initialize the Anthropic client
  AnthropicClient client = AnthropicOkHttpClient.fromEnv();

  String summarizeDocument(String text, List<String> detailsToExtract, Model model, long maxTokens) {
      // Format the details to extract to be placed within the prompt's context
      String detailsToExtractStr = String.join("\n", detailsToExtract);

      // Prompt the model to summarize the sublease agreement
      String prompt = """
          Summarize the following sublease agreement. Focus on these key aspects:

              %s

              Provide the summary in bullet points nested within the XML header for each section. For example:

              <parties involved>
              - Sublessor: [Name]
              // Add more details as needed
              </parties involved>

              If any information is not explicitly stated in the document, note it as "Not specified". Do not preamble.

              Sublease agreement text:
              %s
          """
          .formatted(detailsToExtractStr, text);

      Message response = client.messages().create(MessageCreateParams.builder()
          .model(model)
          .maxTokens(maxTokens)
          .system("You are a legal analyst specializing in real estate law, known for highly accurate and detailed summaries of sublease agreements.")
          .addUserMessage(prompt)
          .build());

      return response.content().stream()
          .flatMap(block -> block.text().stream())
          .findFirst()
          .orElseThrow()
          .text();
  }

  void printSubleaseSummary() {
      String subleaseSummary = summarizeDocument(
          documentText, detailsToExtract, Model.CLAUDE_OPUS_5_6, 16000);
      IO.println(subleaseSummary);
  }
  ```

  ```php PHP
  // Initialize the Anthropic client
  $client = new Client();

  $summarizeDocument = function (
      string $text,
      array $detailsToExtract,
      Model $model = Model::CLAUDE_OPUS_5_6,
      int $maxTokens = 16000,
  ) use ($client): string {
      // Format the details to extract to be placed within the prompt's context
      $detailsToExtractStr = implode("\n", $detailsToExtract);

      // Prompt the model to summarize the sublease agreement
      $prompt = <<<PROMPT
          Summarize the following sublease agreement. Focus on these key aspects:

              {$detailsToExtractStr}

              Provide the summary in bullet points nested within the XML header for each section. For example:

              <parties involved>
              - Sublessor: [Name]
              // Add more details as needed
              </parties involved>

              If any information is not explicitly stated in the document, note it as "Not specified". Do not preamble.

              Sublease agreement text:
              {$text}
          PROMPT;

      $response = $client->messages->create(
          model: $model,
          maxTokens: $maxTokens,
          system: 'You are a legal analyst specializing in real estate law, known for highly accurate and detailed summaries of sublease agreements.',
          messages: [['role' => 'user', 'content' => $prompt]],
      );

      $textBlock = array_find($response->content, fn ($block) => $block instanceof \Anthropic\Messages\TextBlock)
          ?? throw new \RuntimeException('Expected a text block in the response.');

      return $textBlock->text;
  };

  $subleaseSummary = $summarizeDocument($documentText, $detailsToExtract);
  echo $subleaseSummary . "\n";
  ```

  ```ruby Ruby
  # Initialize the Anthropic client
  CLIENT = Anthropic::Client.new

  def summarize_document(text, details_to_extract, model: Anthropic::Model::CLAUDE_OPUS_5_6, max_tokens: 16_000)
    # Format the details to extract to be placed within the prompt's context
    details_to_extract_str = details_to_extract.join("\n")

    # Prompt the model to summarize the sublease agreement
    prompt = <<~PROMPT
      Summarize the following sublease agreement. Focus on these key aspects:

          #{details_to_extract_str}

          Provide the summary in bullet points nested within the XML header for each section. For example:

          <parties involved>
          - Sublessor: [Name]
          // Add more details as needed
          </parties involved>

          If any information is not explicitly stated in the document, note it as "Not specified". Do not preamble.

          Sublease agreement text:
          #{text}
    PROMPT

    response = CLIENT.messages.create(
      model:,
      max_tokens:,
      system_: "You are a legal analyst specializing in real estate law, known for highly accurate and detailed summaries of sublease agreements.",
      messages: [{role: :user, content: prompt}]
    )

    response.content.find { |block| block.is_a?(Anthropic::Models::TextBlock) }.text
  end

  sublease_summary = summarize_document(document_text, details_to_extract)
  puts sublease_summary
  ```

  ```rust Rust
  async fn summarize_document(
      client: &Client,
      text: &str,
      details_to_extract: &[&str],
  ) -> anthropic::Result<String> {
      // Format the details to extract to be placed within the prompt's context
      let details_to_extract_str = details_to_extract.join("\n");

      // Prompt the model to summarize the sublease agreement
      let prompt = format!(
          r#"Summarize the following sublease agreement. Focus on these key aspects:

  {details_to_extract_str}

  Provide the summary in bullet points nested within the XML header for each section. For example:

  <parties involved>
  - Sublessor: [Name]
  // Add more details as needed
  </parties involved>

  If any information is not explicitly stated in the document, note it as "Not specified". Do not preamble.

  Sublease agreement text:
  {text}"#
      );

      let system = "You are a legal analyst specializing in real estate law, known for highly \
                    accurate and detailed summaries of sublease agreements.";
      let question = MessageParam::user(prompt);
      let params = MessageCreateParams::builder()
          .model(Model::ClaudeOpus5_6)
          .max_tokens(16_000)
          .messages([question])
          .system(system)
          .build();
      Ok(client.messages().create(params).await?.text())
  }

  async fn print_summary(document_text: &str, details_to_extract: &[&str]) -> anthropic::Result<()> {
      // Initialize the Anthropic client
      let client = Client::from_env()?;

      let sublease_summary = summarize_document(&client, document_text, details_to_extract).await?;
      println!("{sublease_summary}");
      Ok(())
  }
  ```
</CodeGroup>

This code implements a `summarize_document()` (typescript, go, java: `summarizeDocument()`; php: `$summarizeDocument()`; csharp: `SummarizeDocument()`) function that uses Claude to summarize the contents of a sublease agreement. The function accepts a text string and a list of details to extract as inputs. In this example, the code calls the function with the `document_text` (typescript, go, java, csharp: `documentText`; php: `$documentText`) and `details_to_extract` (typescript, go, java, csharp: `detailsToExtract`; php: `$detailsToExtract`) variables that were defined in the previous code snippets.

Within the function, a prompt is generated for Claude, including the document to be summarized, the details to extract, and specific instructions for summarizing the document. The prompt instructs Claude to respond with a summary of each detail to extract nested within XML headers.

Because the code outputs each section of the summary within tags, each section can be parsed out as a post-processing step. This approach makes it possible to create structured summaries that can be adapted for your use case, so that each summary follows the same pattern.

### Evaluate your prompt

Prompting often requires testing and optimization for it to be production ready. To determine the readiness of your solution, evaluate the quality of your summaries using a systematic process combining quantitative and qualitative methods. Creating a [strong empirical evaluation](https://platform.claude.com/docs/en/test-and-evaluate/develop-tests#build-evaluations) based on your defined success criteria allows you to optimize your prompts. Here are some metrics you might want to include within your empirical evaluation:

<AccordionGroup>
  <Accordion title="ROUGE scores">
    This measures the overlap between the generated summary and an expert-created reference summary. This metric primarily focuses on recall and is useful for evaluating content coverage.
  </Accordion>

  <Accordion title="BLEU scores">
    Although originally developed for machine translation, this metric can be adapted for summarization tasks. BLEU scores measure the precision of n-gram matches between the generated summary and reference summaries. A higher score indicates that the generated summary contains similar phrases and terminology to the reference summary.
  </Accordion>

  <Accordion title="Contextual embedding similarity">
    This metric involves creating vector representations (embeddings) of both the generated and reference summaries. The similarity between these embeddings is then calculated, often using cosine similarity. Higher similarity scores indicate that the generated summary captures the semantic meaning and context of the reference summary, even if the exact wording differs.
  </Accordion>

  <Accordion title="LLM-based grading">
    This method involves using an LLM such as Claude to evaluate the quality of generated summaries against a scoring rubric. The rubric can be tailored to your specific needs, assessing key factors such as accuracy, completeness, and coherence. For implementation guidance, see [Tips for LLM-based grading](https://platform.claude.com/docs/en/test-and-evaluate/develop-tests#tips-for-llm-based-grading).
  </Accordion>

  <Accordion title="Human evaluation">
    In addition to creating the reference summaries, legal experts can also evaluate the quality of the generated summaries. Although this is expensive and time-consuming at scale, this is often done on a few summaries as a validation check before deploying to production.
  </Accordion>
</AccordionGroup>

### Deploy your prompt

Here are some additional considerations to keep in mind as you deploy your solution to production.

1. **Ensure no liability:** Understand the legal implications of errors in the summaries, which could lead to legal liability for your organization or clients. Provide disclaimers or legal notices clarifying that the summaries are generated by AI and should be reviewed by legal professionals.

2. **Handle diverse document types:** This guide discusses how to extract text from PDFs. In the real world, documents might come in a variety of formats (such as PDFs, Word documents, and text files). Ensure your data extraction pipeline can convert all of the file formats you expect to receive.

3. **Parallelize API calls to Claude:** Long documents with a large number of tokens might require up to a minute for Claude to generate a summary. For large document collections, you might want to send API calls to Claude in parallel so that the summaries can be completed in a reasonable timeframe. Refer to Anthropic’s [rate limits](https://platform.claude.com/docs/en/api/rate-limits#rate-limits) to determine the maximum number of API calls that can be performed in parallel.

***

## Improve performance

In complex scenarios, it might be helpful to consider additional strategies to improve performance beyond standard [prompt engineering techniques](https://platform.claude.com/docs/en/build-with-claude/prompt-engineering/overview). Here are some advanced strategies:

### Perform meta-summarization to summarize long documents

Legal summarization often involves handling long documents or many related documents at once, such that you surpass Claude’s context window. You can use a chunking method known as meta-summarization to handle this use case. This technique involves breaking down documents into smaller, manageable chunks and then processing each chunk separately. You can then combine the summaries of each chunk to create a meta-summary of the entire document.

Here’s an example of how to perform meta-summarization:

<CodeGroup exclude="shell">
  <CodeGroupItem language="cURL">
    This workflow needs more logic than a single shell command. Use the Anthropic SDK to run it.
  </CodeGroupItem>

  <CodeGroupItem language="CLI">
    This workflow needs more logic than a single shell command. Use the Anthropic SDK to run it.
  </CodeGroupItem>

  ```python Python
  def chunk_text(text, chunk_size=20000):
      return [text[i : i + chunk_size] for i in range(0, len(text), chunk_size)]


  def summarize_long_document(
      text, details_to_extract, model="claude-opus-5-6", max_tokens=16000
  ):
      # Format the details to extract to be placed within the prompt's context
      details_to_extract_str = "\n".join(details_to_extract)

      # Iterate over chunks and summarize each one
      chunk_summaries = [
          summarize_document(
              chunk, details_to_extract, model=model, max_tokens=max_tokens
          )
          for chunk in chunk_text(text)
      ]

      final_summary_prompt = f"""

      You are looking at the chunked summaries of multiple documents that are all related.
      Combine the following summaries of the document from different truthful sources into a coherent overall summary:

      <chunked_summaries>
      {"".join(chunk_summaries)}
      </chunked_summaries>

      Focus on these key aspects:
      {details_to_extract_str}

      Provide the summary in bullet points nested within the XML header for each section. For example:

      <parties involved>
      - Sublessor: [Name]
      // Add more details as needed
      </parties involved>

      If any information is not explicitly stated in the document, note it as "Not specified". Do not preamble.
      """

      response = client.messages.create(
          model=model,
          max_tokens=max_tokens,
          system="You are a legal expert that summarizes notes on one document.",
          messages=[
              {"role": "user", "content": final_summary_prompt},
          ],
      )

      return next(block.text for block in response.content if block.type == "text")


  long_summary = summarize_long_document(document_text, details_to_extract)
  print(long_summary)
  ```

  ```typescript TypeScript
  function chunkText(text: string, chunkSize = 20000): string[] {
    return Array.from({ length: Math.ceil(text.length / chunkSize) }, (_, index) =>
      text.slice(index * chunkSize, (index + 1) * chunkSize)
    );
  }

  async function summarizeLongDocument(
    text: string,
    detailsToExtract: string[],
    model: Anthropic.Model = "claude-opus-5-6",
    maxTokens = 16000
  ): Promise<string> {
    // Format the details to extract to be placed within the prompt's context
    const detailsToExtractStr = detailsToExtract.join("\n");

    // Iterate over chunks and summarize each one
    const chunkSummaries: string[] = [];
    for (const chunk of chunkText(text)) {
      chunkSummaries.push(await summarizeDocument(chunk, detailsToExtract, model, maxTokens));
    }

    const finalSummaryPrompt = `

      You are looking at the chunked summaries of multiple documents that are all related.
      Combine the following summaries of the document from different truthful sources into a coherent overall summary:

      <chunked_summaries>
      ${chunkSummaries.join("")}
      </chunked_summaries>

      Focus on these key aspects:
      ${detailsToExtractStr}

      Provide the summary in bullet points nested within the XML header for each section. For example:

      <parties involved>
      - Sublessor: [Name]
      // Add more details as needed
      </parties involved>

      If any information is not explicitly stated in the document, note it as "Not specified". Do not preamble.
      `;

    const response = await client.messages.create({
      model,
      max_tokens: maxTokens,
      system: "You are a legal expert that summarizes notes on one document.",
      messages: [{ role: "user", content: finalSummaryPrompt }]
    });

    const textBlock = response.content.find((block) => block.type === "text");
    if (!textBlock) {
      throw new Error("Expected a text block in the response");
    }
    return textBlock.text;
  }

  const longSummary = await summarizeLongDocument(documentText, detailsToExtract);
  console.log(longSummary);
  ```

  ```csharp C#
  IEnumerable<string> ChunkText(string text, int chunkSize = 20000) =>
      text.Chunk(chunkSize).Select(chars => new string(chars));

  async Task<string> SummarizeLongDocument(
      string text,
      IReadOnlyList<string> detailsToExtract,
      Model model = Model.ClaudeOpus5_6,
      long maxTokens = 16000
  )
  {
      // Format the details to extract to be placed within the prompt's context
      var detailsToExtractStr = string.Join("\n", detailsToExtract);

      // Iterate over chunks and summarize each one
      List<string> chunkSummaries = [];
      foreach (var chunk in ChunkText(text))
      {
          chunkSummaries.Add(await SummarizeDocument(chunk, detailsToExtract, model, maxTokens));
      }

      var finalSummaryPrompt = $"""

              You are looking at the chunked summaries of multiple documents that are all related.
              Combine the following summaries of the document from different truthful sources into a coherent overall summary:

              <chunked_summaries>
              {string.Concat(chunkSummaries)}
              </chunked_summaries>

              Focus on these key aspects:
              {detailsToExtractStr}

              Provide the summary in bullet points nested within the XML header for each section. For example:

              <parties involved>
              - Sublessor: [Name]
              // Add more details as needed
              </parties involved>

              If any information is not explicitly stated in the document, note it as "Not specified". Do not preamble.
          """;

      var response = await client.Messages.Create(
          new()
          {
              Model = model,
              MaxTokens = maxTokens,
              System = "You are a legal expert that summarizes notes on one document.",
              Messages = [new UserMessageParam { Content = finalSummaryPrompt }],
          }
      );

      foreach (var block in response.Content)
      {
          if (block.TryPickText(out var textBlock))
          {
              return textBlock.Text;
          }
      }
      throw new InvalidOperationException("Expected a text block in the response.");
  }

  var longSummary = await SummarizeLongDocument(documentText, detailsToExtract);
  Console.WriteLine(longSummary);
  ```

  ```go Go
  func chunkText(text string, chunkSize int) []string {
  	var chunks []string
  	for chunk := range slices.Chunk([]rune(text), chunkSize) {
  		chunks = append(chunks, string(chunk))
  	}
  	return chunks
  }

  func summarizeLongDocument(text string, detailsToExtract []string, model anthropic.Model, maxTokens int64) string {
  	// Format the details to extract to be placed within the prompt's context
  	detailsToExtractStr := strings.Join(detailsToExtract, "\n")

  	// Iterate over chunks and summarize each one
  	var chunkSummaries []string
  	for _, chunk := range chunkText(text, 20000) {
  		chunkSummaries = append(chunkSummaries, summarizeDocument(chunk, detailsToExtract, model, maxTokens))
  	}

  	finalSummaryPrompt := fmt.Sprintf(`

      You are looking at the chunked summaries of multiple documents that are all related.
      Combine the following summaries of the document from different truthful sources into a coherent overall summary:

      <chunked_summaries>
      %s
      </chunked_summaries>

      Focus on these key aspects:
      %s

      Provide the summary in bullet points nested within the XML header for each section. For example:

      <parties involved>
      - Sublessor: [Name]
      // Add more details as needed
      </parties involved>

      If any information is not explicitly stated in the document, note it as "Not specified". Do not preamble.
      `, strings.Join(chunkSummaries, ""), detailsToExtractStr)

  	response, err := client.Messages.New(context.Background(), anthropic.MessageNewParams{
  		Model:     model,
  		MaxTokens: maxTokens,
  		System: []anthropic.TextBlockParam{
  			{Text: "You are a legal expert that summarizes notes on one document."},
  		},
  		Messages: []anthropic.MessageParam{
  			anthropic.NewUserMessage(anthropic.NewTextBlock(finalSummaryPrompt)),
  		},
  	})
  	if err != nil {
  		log.Fatal(err)
  	}

  	for _, block := range response.Content {
  		if textBlock, ok := block.AsAny().(anthropic.TextBlock); ok {
  			return textBlock.Text
  		}
  	}
  	panic("expected a text block in the response")
  }

  // printLongSummary summarizes the sublease agreement chunk by chunk and prints the combined summary.
  func printLongSummary() {
  	longSummary := summarizeLongDocument(documentText, detailsToExtract, anthropic.ModelClaudeOpus5_6, 16000)
  	fmt.Println(longSummary)
  }
  ```

  ```java Java
  List<String> chunkText(String text, int chunkSize) {
      return IntStream.iterate(0, start -> start < text.length(), start -> start + chunkSize)
          .mapToObj(start -> text.substring(start, Math.min(start + chunkSize, text.length())))
          .toList();
  }

  String summarizeLongDocument(String text, List<String> detailsToExtract, Model model, long maxTokens) {
      // Format the details to extract to be placed within the prompt's context
      String detailsToExtractStr = String.join("\n", detailsToExtract);

      // Iterate over chunks and summarize each one
      String chunkSummaries = chunkText(text, 20000).stream()
          .map(chunk -> summarizeDocument(chunk, detailsToExtract, model, maxTokens))
          .collect(Collectors.joining());

      String finalSummaryPrompt = """

              You are looking at the chunked summaries of multiple documents that are all related.
              Combine the following summaries of the document from different truthful sources into a coherent overall summary:

              <chunked_summaries>
              %s
              </chunked_summaries>

              Focus on these key aspects:
              %s

              Provide the summary in bullet points nested within the XML header for each section. For example:

              <parties involved>
              - Sublessor: [Name]
              // Add more details as needed
              </parties involved>

              If any information is not explicitly stated in the document, note it as "Not specified". Do not preamble.
          """
          .formatted(chunkSummaries, detailsToExtractStr);

      Message response = client.messages().create(MessageCreateParams.builder()
          .model(model)
          .maxTokens(maxTokens)
          .system("You are a legal expert that summarizes notes on one document.")
          .addUserMessage(finalSummaryPrompt)
          .build());

      return response.content().stream()
          .flatMap(block -> block.text().stream())
          .findFirst()
          .orElseThrow()
          .text();
  }

  void printLongSummary() {
      String longSummary = summarizeLongDocument(
          documentText, detailsToExtract, Model.CLAUDE_OPUS_5_6, 16000);
      IO.println(longSummary);
  }
  ```

  ```php PHP
  $chunkText = fn (string $text, int $chunkSize = 20000): array => mb_str_split($text, $chunkSize);

  $summarizeLongDocument = function (
      string $text,
      array $detailsToExtract,
      Model $model = Model::CLAUDE_OPUS_5_6,
      int $maxTokens = 16000,
  ) use ($client, $chunkText, $summarizeDocument): string {
      // Format the details to extract to be placed within the prompt's context
      $detailsToExtractStr = implode("\n", $detailsToExtract);

      // Iterate over chunks and summarize each one
      $chunkSummaries = array_map(
          fn (string $chunk) => $summarizeDocument($chunk, $detailsToExtract, $model, $maxTokens),
          $chunkText($text),
      );
      $chunkSummariesStr = implode('', $chunkSummaries);

      $finalSummaryPrompt = <<<PROMPT

              You are looking at the chunked summaries of multiple documents that are all related.
              Combine the following summaries of the document from different truthful sources into a coherent overall summary:

              <chunked_summaries>
              {$chunkSummariesStr}
              </chunked_summaries>

              Focus on these key aspects:
              {$detailsToExtractStr}

              Provide the summary in bullet points nested within the XML header for each section. For example:

              <parties involved>
              - Sublessor: [Name]
              // Add more details as needed
              </parties involved>

              If any information is not explicitly stated in the document, note it as "Not specified". Do not preamble.
          PROMPT;

      $response = $client->messages->create(
          model: $model,
          maxTokens: $maxTokens,
          system: 'You are a legal expert that summarizes notes on one document.',
          messages: [['role' => 'user', 'content' => $finalSummaryPrompt]],
      );

      $textBlock = array_find($response->content, fn ($block) => $block instanceof \Anthropic\Messages\TextBlock)
          ?? throw new \RuntimeException('Expected a text block in the response.');

      return $textBlock->text;
  };

  $longSummary = $summarizeLongDocument($documentText, $detailsToExtract);
  echo $longSummary . "\n";
  ```

  ```ruby Ruby
  def chunk_text(text, chunk_size: 20_000)
    text.chars.each_slice(chunk_size).map(&:join)
  end

  def summarize_long_document(text, details_to_extract, model: Anthropic::Model::CLAUDE_OPUS_5_6, max_tokens: 16_000)
    # Format the details to extract to be placed within the prompt's context
    details_to_extract_str = details_to_extract.join("\n")

    # Iterate over chunks and summarize each one
    chunk_summaries = chunk_text(text).map do |chunk|
      summarize_document(chunk, details_to_extract, model:, max_tokens:)
    end

    final_summary_prompt = <<~PROMPT

          You are looking at the chunked summaries of multiple documents that are all related.
          Combine the following summaries of the document from different truthful sources into a coherent overall summary:

          <chunked_summaries>
          #{chunk_summaries.join}
          </chunked_summaries>

          Focus on these key aspects:
          #{details_to_extract_str}

          Provide the summary in bullet points nested within the XML header for each section. For example:

          <parties involved>
          - Sublessor: [Name]
          // Add more details as needed
          </parties involved>

          If any information is not explicitly stated in the document, note it as "Not specified". Do not preamble.
    PROMPT

    response = CLIENT.messages.create(
      model:,
      max_tokens:,
      system_: "You are a legal expert that summarizes notes on one document.",
      messages: [{role: :user, content: final_summary_prompt}]
    )

    response.content.find { |block| block.is_a?(Anthropic::Models::TextBlock) }.text
  end

  long_summary = summarize_long_document(document_text, details_to_extract)
  puts long_summary
  ```

  ```rust Rust
  fn chunk_text(text: &str, chunk_size: usize) -> Vec<String> {
      let chars: Vec<_> = text.chars().collect();
      chars.chunks(chunk_size).map(String::from_iter).collect()
  }

  async fn summarize_long_document(
      client: &Client,
      text: &str,
      details_to_extract: &[&str],
  ) -> anthropic::Result<String> {
      // Format the details to extract to be placed within the prompt's context
      let details_to_extract_str = details_to_extract.join("\n");

      // Iterate over chunks and summarize each one
      let mut chunk_summaries = String::new();
      for chunk in chunk_text(text, 20_000) {
          chunk_summaries += &summarize_document(client, &chunk, details_to_extract).await?;
      }

      let final_summary_prompt = format!(
          r#"You are looking at the chunked summaries of multiple documents that are all related.
  Combine the following summaries of the document from different truthful sources into a coherent overall summary:

  <chunked_summaries>
  {chunk_summaries}
  </chunked_summaries>

  Focus on these key aspects:
  {details_to_extract_str}

  Provide the summary in bullet points nested within the XML header for each section. For example:

  <parties involved>
  - Sublessor: [Name]
  // Add more details as needed
  </parties involved>

  If any information is not explicitly stated in the document, note it as "Not specified". Do not preamble."#
      );

      let question = MessageParam::user(final_summary_prompt);
      let params = MessageCreateParams::builder()
          .model(Model::ClaudeOpus5_6)
          .max_tokens(16_000)
          .messages([question])
          .system("You are a legal expert that summarizes notes on one document.")
          .build();
      Ok(client.messages().create(params).await?.text())
  }

  async fn print_long_summary(
      document_text: &str,
      details_to_extract: &[&str],
  ) -> anthropic::Result<()> {
      // Initialize the Anthropic client
      let client = Client::from_env()?;

      let long_summary = summarize_long_document(&client, document_text, details_to_extract).await?;
      println!("{long_summary}");
      Ok(())
  }
  ```
</CodeGroup>

The `summarize_long_document()` (typescript, go, java: `summarizeLongDocument()`; php: `$summarizeLongDocument()`; csharp: `SummarizeLongDocument()`) function builds upon the earlier `summarize_document()` (typescript, go, java: `summarizeDocument()`; php: `$summarizeDocument()`; csharp: `SummarizeDocument()`) function by splitting the document into smaller chunks and summarizing each chunk individually.

The code achieves this by applying the `summarize_document()` (typescript, go, java: `summarizeDocument()`; php: `$summarizeDocument()`; csharp: `SummarizeDocument()`) function to each chunk of 20,000 characters within the original document. The individual summaries are then combined, and a final summary is created from these chunk summaries.

Note that the `summarize_long_document()` (typescript, go, java: `summarizeLongDocument()`; php: `$summarizeLongDocument()`; csharp: `SummarizeLongDocument()`) function isn’t strictly necessary for the example PDF, as the entire document fits within Claude’s context window. However, it becomes essential for documents exceeding Claude’s context window or when summarizing multiple related documents together. Regardless, this meta-summarization technique often captures additional important details in the final summary that were missed in the earlier single-summary approach.

### Use summary indexed documents to explore a large collection of documents

Searching a collection of documents with an LLM usually involves retrieval-augmented generation (RAG). However, in scenarios involving large documents or when precise information retrieval is crucial, a basic RAG approach might be insufficient. Summary indexed documents is an advanced RAG approach that provides a more efficient way of ranking documents for retrieval, using less context than traditional RAG methods. In this approach, you first use Claude to generate a concise summary for each document in your corpus, and then use Claude to rank the relevance of each summary to the query being asked. For further details on this approach, including a code-based example, see the summary indexed documents section in the [summarization recipe](https://platform.claude.com/cookbook/capabilities-summarization-guide).

### Fine-tune Claude to learn from your dataset

Another advanced technique to improve Claude’s ability to generate summaries is fine-tuning. Fine-tuning involves training Claude on a custom dataset that specifically aligns with your legal summarization needs, ensuring that Claude adapts to your use case. Here’s an overview on how to perform fine-tuning:

1. **Identify errors:** Start by collecting instances where Claude’s summaries are inadequate. This could include missing critical legal details, misunderstanding context, or using inappropriate legal terminology.

2. **Curate a dataset:** Once you’ve identified these issues, compile a dataset of these problematic examples. This dataset should include the original legal documents alongside your corrected summaries, ensuring that Claude learns the behavior you want.

3. **Perform fine-tuning:** Fine-tuning involves retraining the model on your curated dataset to adjust its weights and parameters. This retraining helps Claude better adapt to the specific requirements of your legal domain, improving its ability to summarize documents according to your standards.

4. **Improve iteratively:** Fine-tuning is not a one-time process. As Claude continues to generate summaries, you can iteratively add new examples where it has underperformed, further refining its capabilities. Over time, this continuous feedback loop will result in a model that is highly specialized for your legal summarization tasks.

<Tip>
  Fine-tuning is currently only available through Amazon Bedrock. Additional details are available in the [AWS launch blog](https://aws.amazon.com/blogs/machine-learning/fine-tune-anthropics-claude-3-haiku-in-amazon-bedrock-to-boost-model-accuracy-and-quality/).
</Tip>

<CardGroup cols={2}>
  <Card title="Summarization recipe" icon="link" href="https://platform.claude.com/cookbook/capabilities-summarization-guide">
    View a fully implemented code-based example of how to use Claude to summarize contracts.
  </Card>

  <Card title="Citations recipe" icon="link" href="https://platform.claude.com/cookbook/misc-using-citations">
    Explore the Citations recipe for guidance on how to ensure accuracy and explainability of information.
  </Card>
</CardGroup>