---
title: Ticket routing
url: https://platform.claude.com/docs/en/about-claude/use-case-guides/ticket-routing
description: Classify customer support tickets by intent, urgency, and other criteria with Claude, then evaluate and improve the routing.
---

This guide shows how to route customer support tickets with Claude. It covers why Claude suits the task, how to write and deploy a classification prompt, and how to evaluate and improve it.

## Prerequisites

* The Anthropic SDK installed
* A credential for the Claude API, such as [Workload Identity Federation](https://platform.claude.com/docs/en/manage-claude/workload-identity-federation) for a service or [CLI sign-in](https://platform.claude.com/docs/en/cli-sdks-libraries/cli/authentication) on your own machine
* Access to, and familiarity with, your existing support ticketing system
* A sample set of historical support tickets for testing

## Why use Claude for ticket routing

Here are some key indicators that you should use an LLM such as Claude instead of traditional ML approaches for your classification task:

<AccordionGroup>
  <Accordion title="You have limited labeled training data available">
    Traditional ML processes require massive labeled datasets. Claude’s pre-trained model can effectively classify tickets with just a few dozen labeled examples, significantly reducing data preparation time and costs.
  </Accordion>

  <Accordion title="Your classification categories are likely to change or evolve over time">
    Once a traditional ML approach has been established, changing it is a laborious and data-intensive undertaking. On the other hand, as your product or customer needs evolve, Claude can easily adapt to changes in class definitions or new classes without extensive relabeling of training data.
  </Accordion>

  <Accordion title="You need to handle complex, unstructured text inputs">
    Traditional ML models often struggle with unstructured data and require extensive feature engineering. Claude’s advanced language understanding allows for accurate classification based on content and context, rather than relying on strict ontological structures.
  </Accordion>

  <Accordion title="Your classification rules are based on semantic understanding">
    Traditional ML approaches often rely on bag-of-words models or simple pattern matching. Claude excels at applying underlying rules when classes are defined by conditions rather than examples.
  </Accordion>

  <Accordion title="You need explanations for classification decisions">
    Many traditional ML models provide little insight into their decision-making process. Claude can give a short explanation of each classification, which helps your team trust the automation and adjust it when needed.
  </Accordion>

  <Accordion title="You want to handle edge cases and ambiguous tickets more effectively">
    Traditional ML systems often struggle with outliers and ambiguous inputs, frequently misclassifying them or defaulting to a catch-all category. Claude’s natural language processing capabilities allow it to better interpret context and nuance in support tickets, potentially reducing the number of misrouted or unclassified tickets that require manual intervention.
  </Accordion>

  <Accordion title="You need multilingual support without maintaining separate models">
    Traditional ML approaches typically require separate models or extensive translation processes for each supported language. Claude’s multilingual capabilities allow it to classify tickets in various languages without the need for separate models or extensive translation processes, streamlining support for global customer bases.
  </Accordion>
</AccordionGroup>

***

## Build and deploy your LLM support workflow

### Understand your current support approach

Before you automate, it’s crucial to understand your existing ticketing system. Start by investigating how your support team currently handles ticket routing.

Consider questions such as:

* What criteria are used to determine what SLA/service offering is applied?
* Is ticket routing used to determine which tier of support or product specialist a ticket goes to?
* Are there any automated rules or workflows already in place? In what cases do they fail?
* How are edge cases or ambiguous tickets handled?
* How does the team prioritize tickets?

The more you know about how humans handle certain cases, the better you can work with Claude to do the task.

### Define user intent categories

A well-defined list of user intent categories is crucial for accurate support ticket classification with Claude. Claude’s ability to route tickets effectively within your system is directly proportional to how well-defined your system’s categories are.

Here are some example user intent categories and subcategories.

<AccordionGroup>
  <Accordion title="Technical issue">
    * Hardware problem
    * Software bug
    * Compatibility issue
    * Performance problem
  </Accordion>

  <Accordion title="Account management">
    * Password reset
    * Account access issues
    * Billing inquiries
    * Subscription changes
  </Accordion>

  <Accordion title="Product information">
    * Feature inquiries
    * Product compatibility questions
    * Pricing information
    * Availability inquiries
  </Accordion>

  <Accordion title="User guidance">
    * How-to questions
    * Feature usage assistance
    * Best practices advice
    * Troubleshooting guidance
  </Accordion>

  <Accordion title="Feedback">
    * Bug reports
    * Feature requests
    * General feedback or suggestions
    * Complaints
  </Accordion>

  <Accordion title="Order-related">
    * Order status inquiries
    * Shipping information
    * Returns and exchanges
    * Order modifications
  </Accordion>

  <Accordion title="Service request">
    * Installation assistance
    * Upgrade requests
    * Maintenance scheduling
    * Service cancellation
  </Accordion>

  <Accordion title="Security concerns">
    * Data privacy inquiries
    * Suspicious activity reports
    * Security feature assistance
  </Accordion>

  <Accordion title="Compliance and legal">
    * Regulatory compliance questions
    * Terms of service inquiries
    * Legal documentation requests
  </Accordion>

  <Accordion title="Emergency support">
    * Critical system failures
    * Urgent security issues
    * Time-sensitive problems
  </Accordion>

  <Accordion title="Training and education">
    * Product training requests
    * Documentation inquiries
    * Webinar or workshop information
  </Accordion>

  <Accordion title="Integration and API">
    * Integration assistance
    * API usage questions
    * Third-party compatibility inquiries
  </Accordion>
</AccordionGroup>

In addition to intent, ticket routing and prioritization might also be influenced by other factors such as urgency, customer type, SLAs, or language. Be sure to consider other routing criteria when building your automated routing system.

### Establish success criteria

Work with your support team to [define clear success criteria](https://platform.claude.com/docs/en/test-and-evaluate/develop-tests) with measurable benchmarks, thresholds, and goals.

Here are some standard criteria and benchmarks when using LLMs for support ticket routing:

<AccordionGroup>
  <Accordion title="Classification consistency">
    This metric assesses how consistently Claude classifies similar tickets over time. It’s crucial for maintaining routing reliability. Measure this by periodically testing the model with a set of standardized inputs and aiming for a consistency rate of 95 percent or higher.
  </Accordion>

  <Accordion title="Adaptation speed">
    This measures how quickly Claude can adapt to new categories or changing ticket patterns. Test this by introducing new ticket types and measuring the time it takes for the model to achieve satisfactory accuracy (for example, more than 90 percent) on these new categories. Aim for adaptation within 50–100 sample tickets.
  </Accordion>

  <Accordion title="Multilingual handling">
    This assesses Claude’s ability to accurately route tickets in multiple languages. Measure the routing accuracy across different languages, aiming for no more than a 5–10 percent drop in accuracy for non-primary languages.
  </Accordion>

  <Accordion title="Edge case handling">
    This evaluates Claude’s performance on unusual or complex tickets. Create a test set of edge cases and measure the routing accuracy, aiming for at least 80 percent accuracy on these challenging inputs.
  </Accordion>

  <Accordion title="Bias mitigation">
    This measures Claude’s fairness in routing across different customer demographics. Regularly audit routing decisions for potential biases, aiming for consistent routing accuracy (within 2–3 percent) across all customer groups.
  </Accordion>

  <Accordion title="Prompt efficiency">
    In situations where minimizing token count is crucial, this criterion assesses how well Claude performs with minimal context. Measure routing accuracy with varying amounts of context provided, aiming for at least 90 percent accuracy with just the ticket title and a brief description.
  </Accordion>

  <Accordion title="Explainability score">
    This evaluates the quality and relevance of Claude’s explanations for its routing decisions. Human raters can score explanations on a scale (for example, 1–5), with the goal of achieving an average score of 4 or higher.
  </Accordion>
</AccordionGroup>

Here are some common success criteria that might be useful regardless of whether an LLM is used:

<AccordionGroup>
  <Accordion title="Routing accuracy">
    Routing accuracy measures how often tickets are correctly assigned to the appropriate team or individual on the first try. This is typically measured as a percentage of correctly routed tickets out of total tickets. Industry benchmarks often aim for 90–95 percent accuracy, though this can vary based on the complexity of the support structure.
  </Accordion>

  <Accordion title="Time-to-assignment">
    This metric tracks how quickly tickets are assigned after being submitted. Faster assignment times generally lead to quicker resolutions and improved customer satisfaction. Best-in-class systems often achieve average assignment times of under 5 minutes, with many aiming for near-instantaneous routing (which is possible with LLM implementations).
  </Accordion>

  <Accordion title="Rerouting rate">
    The rerouting rate indicates how often tickets need to be reassigned after initial routing. A lower rate suggests more accurate initial routing. Aim for a rerouting rate below 10 percent, with top-performing systems achieving rates as low as 5 percent or less.
  </Accordion>

  <Accordion title="First-contact resolution rate">
    This measures the percentage of tickets resolved during the first interaction with the customer. Higher rates indicate efficient routing and well-prepared support teams. Industry benchmarks typically range from 70 to 75 percent, with top performers achieving rates of 80 percent or higher.
  </Accordion>

  <Accordion title="Average handling time">
    Average handling time measures how long it takes to resolve a ticket from start to finish. Efficient routing can significantly reduce this time. Benchmarks vary widely by industry and complexity, but many organizations aim to keep average handling time under 24 hours for non-critical issues.
  </Accordion>

  <Accordion title="Customer satisfaction scores">
    Often measured through post-interaction surveys, these scores reflect overall customer happiness with the support process. Effective routing contributes to higher satisfaction. Aim for CSAT scores of 90 percent or higher, with top performers often achieving satisfaction rates of at least 95 percent.
  </Accordion>

  <Accordion title="Escalation rate">
    This measures how often tickets need to be escalated to higher tiers of support. Lower escalation rates often indicate more accurate initial routing. Strive for an escalation rate below 20 percent, with best-in-class systems achieving rates of 10 percent or less.
  </Accordion>

  <Accordion title="Agent productivity">
    This metric looks at how many tickets agents can handle effectively after implementing the routing solution. Improved routing should increase productivity. Measure this by tracking tickets resolved per agent per day or hour, aiming for a 10–20 percent improvement after implementing a new routing system.
  </Accordion>

  <Accordion title="Self-service deflection rate">
    This measures the percentage of potential tickets resolved through self-service options before entering the routing system. Higher rates indicate effective pre-routing triage. Aim for a deflection rate of 20–30 percent, with top performers achieving rates of 40 percent or higher.
  </Accordion>

  <Accordion title="Cost per ticket">
    This metric calculates the average cost to resolve each support ticket. Efficient routing should help reduce this cost over time. Although benchmarks vary widely, many organizations aim to reduce cost per ticket by 10–15 percent after implementing an improved routing system.
  </Accordion>
</AccordionGroup>

### Choose the right Claude model

The choice of model depends on the trade-offs among cost, accuracy, and response time.

Claude Haiku 5.5 (`claude-haiku-5-5`) suits ticket routing: it’s the fastest and most cost-effective current model, and at `low` effort it handles simple, high-volume requests such as classification. If your classification problem requires deep subject matter expertise, a large volume of intent categories, or complex reasoning, you may opt for the [larger Sonnet model](https://platform.claude.com/docs/en/models/overview).

### Build a strong prompt

Ticket routing is a type of classification task. Claude analyzes the content of a support ticket and classifies it into predefined categories based on the issue type, urgency, required expertise, or other relevant factors.

Write a ticket classification prompt. It contains the text of the support request and asks Claude for two things: a one-sentence summary of the request and its intent.

<Tip>
  Try the [metaprompt recipe from the Claude Cookbook](https://colab.research.google.com/github/anthropics/claude-cookbooks/blob/main/misc/metaprompt.ipynb) to have Claude write a first draft for you.
</Tip>

Here’s an example ticket routing classification prompt:

<CodeGroup exclude="shell">
  <CodeGroupItem language="cURL">
    Build the prompt in code.
  </CodeGroupItem>

  <CodeGroupItem language="CLI">
    Build the prompt in code.
  </CodeGroupItem>

  ```python Python
  def classify_support_request(ticket_contents):
      # Define the prompt for the classification task
      classification_prompt = f"""You will be acting as a customer support ticket classification system. Your task is to analyze customer support requests and output the appropriate classification intent for each request, along with a one-sentence summary of the request.

          Here is the customer support request you need to classify:

          <request>{ticket_contents}</request>

          Please carefully analyze the above request to determine the customer's core intent and needs. Consider what the customer is asking for or has concerns about.

          First, write a one-sentence summary of the request inside <summary> tags.

          Then, output the appropriate classification label for the request inside an <intent> tag. The valid intents are:
          <intents>
          <intent>Support, Feedback, Complaint</intent>
          <intent>Order Tracking</intent>
          <intent>Refund/Exchange</intent>
          </intents>

          A request may have ONLY ONE applicable intent. Only include the intent that is most applicable to the request.

          As an example, consider the following request:
          <request>Hello! I had high-speed fiber internet installed on Saturday and my installer, Kevin, was absolutely fantastic! Where can I send my positive review? Thanks for your help!</request>

          Here is an example of how your output should be formatted (for the above example request):
          <summary>The user seeks information in order to leave positive feedback.</summary>
          <intent>Support, Feedback, Complaint</intent>

          Here are a few more examples:
          <examples>
          <example 2>
          Example 2 Input:
          <request>I wanted to write and personally thank you for the compassion you showed towards my family during my father's funeral this past weekend. Your staff was so considerate and helpful throughout this whole process; it really took a load off our shoulders. The visitation brochures were beautiful. We'll never forget the kindness you showed us and we are so appreciative of how smoothly the proceedings went. Thank you, again, Amarantha Hill on behalf of the Hill Family.</request>

          Example 2 Output:
          <summary>User leaves a positive review of their experience.</summary>
          <intent>Support, Feedback, Complaint</intent>
          </example 2>
          <example 3>

          […]

          </example 8>
          <example 9>
          Example 9 Input:
          <request>Your website keeps sending ad-popups that block the entire screen. It took me twenty minutes just to finally find the phone number to call and complain. How can I possibly access my account information with all of these popups? Can you access my account for me, since your website is broken? I need to know what the address is on file.</request>

          Example 9 Output:
          <summary>The user requests help accessing their web account information.</summary>
          <intent>Support, Feedback, Complaint</intent>
          </example 9>

          Remember to always include your one-sentence summary before your intent output. The summary should be enclosed in <summary> tags and the intent in <intent> tags. Return only the summary and the intent.
          """
  ```

  ```typescript TypeScript
  function classifySupportRequest(ticketContents: string) {
    // Define the prompt for the classification task
    const classificationPrompt = `You will be acting as a customer support ticket classification system. Your task is to analyze customer support requests and output the appropriate classification intent for each request, along with a one-sentence summary of the request.

      Here is the customer support request you need to classify:

      <request>${ticketContents}</request>

      Please carefully analyze the above request to determine the customer's core intent and needs. Consider what the customer is asking for or has concerns about.

      First, write a one-sentence summary of the request inside <summary> tags.

      Then, output the appropriate classification label for the request inside an <intent> tag. The valid intents are:
      <intents>
      <intent>Support, Feedback, Complaint</intent>
      <intent>Order Tracking</intent>
      <intent>Refund/Exchange</intent>
      </intents>

      A request may have ONLY ONE applicable intent. Only include the intent that is most applicable to the request.

      As an example, consider the following request:
      <request>Hello! I had high-speed fiber internet installed on Saturday and my installer, Kevin, was absolutely fantastic! Where can I send my positive review? Thanks for your help!</request>

      Here is an example of how your output should be formatted (for the above example request):
      <summary>The user seeks information in order to leave positive feedback.</summary>
      <intent>Support, Feedback, Complaint</intent>

      Here are a few more examples:
      <examples>
      <example 2>
      Example 2 Input:
      <request>I wanted to write and personally thank you for the compassion you showed towards my family during my father's funeral this past weekend. Your staff was so considerate and helpful throughout this whole process; it really took a load off our shoulders. The visitation brochures were beautiful. We'll never forget the kindness you showed us and we are so appreciative of how smoothly the proceedings went. Thank you, again, Amarantha Hill on behalf of the Hill Family.</request>

      Example 2 Output:
      <summary>User leaves a positive review of their experience.</summary>
      <intent>Support, Feedback, Complaint</intent>
      </example 2>
      <example 3>

      […]

      </example 8>
      <example 9>
      Example 9 Input:
      <request>Your website keeps sending ad-popups that block the entire screen. It took me twenty minutes just to finally find the phone number to call and complain. How can I possibly access my account information with all of these popups? Can you access my account for me, since your website is broken? I need to know what the address is on file.</request>

      Example 9 Output:
      <summary>The user requests help accessing their web account information.</summary>
      <intent>Support, Feedback, Complaint</intent>
      </example 9>

      Remember to always include your one-sentence summary before your intent output. The summary should be enclosed in <summary> tags and the intent in <intent> tags. Return only the summary and the intent.
      `;
  }
  ```

  ```csharp C#
  void ClassifySupportRequest(string ticketContents)
  {
      // Define the prompt for the classification task
      var classificationPrompt = $"""
          You will be acting as a customer support ticket classification system. Your task is to analyze customer support requests and output the appropriate classification intent for each request, along with a one-sentence summary of the request.

          Here is the customer support request you need to classify:

          <request>{ticketContents}</request>

          Please carefully analyze the above request to determine the customer's core intent and needs. Consider what the customer is asking for or has concerns about.

          First, write a one-sentence summary of the request inside <summary> tags.

          Then, output the appropriate classification label for the request inside an <intent> tag. The valid intents are:
          <intents>
          <intent>Support, Feedback, Complaint</intent>
          <intent>Order Tracking</intent>
          <intent>Refund/Exchange</intent>
          </intents>

          A request may have ONLY ONE applicable intent. Only include the intent that is most applicable to the request.

          As an example, consider the following request:
          <request>Hello! I had high-speed fiber internet installed on Saturday and my installer, Kevin, was absolutely fantastic! Where can I send my positive review? Thanks for your help!</request>

          Here is an example of how your output should be formatted (for the above example request):
          <summary>The user seeks information in order to leave positive feedback.</summary>
          <intent>Support, Feedback, Complaint</intent>

          Here are a few more examples:
          <examples>
          <example 2>
          Example 2 Input:
          <request>I wanted to write and personally thank you for the compassion you showed towards my family during my father's funeral this past weekend. Your staff was so considerate and helpful throughout this whole process; it really took a load off our shoulders. The visitation brochures were beautiful. We'll never forget the kindness you showed us and we are so appreciative of how smoothly the proceedings went. Thank you, again, Amarantha Hill on behalf of the Hill Family.</request>

          Example 2 Output:
          <summary>User leaves a positive review of their experience.</summary>
          <intent>Support, Feedback, Complaint</intent>
          </example 2>
          <example 3>

          […]

          </example 8>
          <example 9>
          Example 9 Input:
          <request>Your website keeps sending ad-popups that block the entire screen. It took me twenty minutes just to finally find the phone number to call and complain. How can I possibly access my account information with all of these popups? Can you access my account for me, since your website is broken? I need to know what the address is on file.</request>

          Example 9 Output:
          <summary>The user requests help accessing their web account information.</summary>
          <intent>Support, Feedback, Complaint</intent>
          </example 9>

          Remember to always include your one-sentence summary before your intent output. The summary should be enclosed in <summary> tags and the intent in <intent> tags. Return only the summary and the intent.
          """;
  }
  ```

  ```go Go
  func classifySupportRequest(ticketContents string) {
  	// Define the prompt for the classification task
  	classificationPrompt := `You will be acting as a customer support ticket classification system. Your task is to analyze customer support requests and output the appropriate classification intent for each request, along with a one-sentence summary of the request.

  		Here is the customer support request you need to classify:

  		<request>` + ticketContents + `</request>

  		Please carefully analyze the above request to determine the customer's core intent and needs. Consider what the customer is asking for or has concerns about.

  		First, write a one-sentence summary of the request inside <summary> tags.

  		Then, output the appropriate classification label for the request inside an <intent> tag. The valid intents are:
  		<intents>
  		<intent>Support, Feedback, Complaint</intent>
  		<intent>Order Tracking</intent>
  		<intent>Refund/Exchange</intent>
  		</intents>

  		A request may have ONLY ONE applicable intent. Only include the intent that is most applicable to the request.

  		As an example, consider the following request:
  		<request>Hello! I had high-speed fiber internet installed on Saturday and my installer, Kevin, was absolutely fantastic! Where can I send my positive review? Thanks for your help!</request>

  		Here is an example of how your output should be formatted (for the above example request):
  		<summary>The user seeks information in order to leave positive feedback.</summary>
  		<intent>Support, Feedback, Complaint</intent>

  		Here are a few more examples:
  		<examples>
  		<example 2>
  		Example 2 Input:
  		<request>I wanted to write and personally thank you for the compassion you showed towards my family during my father's funeral this past weekend. Your staff was so considerate and helpful throughout this whole process; it really took a load off our shoulders. The visitation brochures were beautiful. We'll never forget the kindness you showed us and we are so appreciative of how smoothly the proceedings went. Thank you, again, Amarantha Hill on behalf of the Hill Family.</request>

  		Example 2 Output:
  		<summary>User leaves a positive review of their experience.</summary>
  		<intent>Support, Feedback, Complaint</intent>
  		</example 2>
  		<example 3>

  		[…]

  		</example 8>
  		<example 9>
  		Example 9 Input:
  		<request>Your website keeps sending ad-popups that block the entire screen. It took me twenty minutes just to finally find the phone number to call and complain. How can I possibly access my account information with all of these popups? Can you access my account for me, since your website is broken? I need to know what the address is on file.</request>

  		Example 9 Output:
  		<summary>The user requests help accessing their web account information.</summary>
  		<intent>Support, Feedback, Complaint</intent>
  		</example 9>

  		Remember to always include your one-sentence summary before your intent output. The summary should be enclosed in <summary> tags and the intent in <intent> tags. Return only the summary and the intent.
  		`
  	// ...
  }
  ```

  ```java Java
  void classifySupportRequest(String ticketContents) {
      // Define the prompt for the classification task
      String classificationPrompt = """
          You will be acting as a customer support ticket classification system. Your task is to analyze customer support requests and output the appropriate classification intent for each request, along with a one-sentence summary of the request.

          Here is the customer support request you need to classify:

          <request>%s</request>

          Please carefully analyze the above request to determine the customer's core intent and needs. Consider what the customer is asking for or has concerns about.

          First, write a one-sentence summary of the request inside <summary> tags.

          Then, output the appropriate classification label for the request inside an <intent> tag. The valid intents are:
          <intents>
          <intent>Support, Feedback, Complaint</intent>
          <intent>Order Tracking</intent>
          <intent>Refund/Exchange</intent>
          </intents>

          A request may have ONLY ONE applicable intent. Only include the intent that is most applicable to the request.

          As an example, consider the following request:
          <request>Hello! I had high-speed fiber internet installed on Saturday and my installer, Kevin, was absolutely fantastic! Where can I send my positive review? Thanks for your help!</request>

          Here is an example of how your output should be formatted (for the above example request):
          <summary>The user seeks information in order to leave positive feedback.</summary>
          <intent>Support, Feedback, Complaint</intent>

          Here are a few more examples:
          <examples>
          <example 2>
          Example 2 Input:
          <request>I wanted to write and personally thank you for the compassion you showed towards my family during my father's funeral this past weekend. Your staff was so considerate and helpful throughout this whole process; it really took a load off our shoulders. The visitation brochures were beautiful. We'll never forget the kindness you showed us and we are so appreciative of how smoothly the proceedings went. Thank you, again, Amarantha Hill on behalf of the Hill Family.</request>

          Example 2 Output:
          <summary>User leaves a positive review of their experience.</summary>
          <intent>Support, Feedback, Complaint</intent>
          </example 2>
          <example 3>

          […]

          </example 8>
          <example 9>
          Example 9 Input:
          <request>Your website keeps sending ad-popups that block the entire screen. It took me twenty minutes just to finally find the phone number to call and complain. How can I possibly access my account information with all of these popups? Can you access my account for me, since your website is broken? I need to know what the address is on file.</request>

          Example 9 Output:
          <summary>The user requests help accessing their web account information.</summary>
          <intent>Support, Feedback, Complaint</intent>
          </example 9>

          Remember to always include your one-sentence summary before your intent output. The summary should be enclosed in <summary> tags and the intent in <intent> tags. Return only the summary and the intent.
          """.formatted(ticketContents);
  }
  ```

  ```php PHP
  function classifySupportRequest(string $ticketContents): void
  {
      // Define the prompt for the classification task
      $classificationPrompt = <<<PROMPT
          You will be acting as a customer support ticket classification system. Your task is to analyze customer support requests and output the appropriate classification intent for each request, along with a one-sentence summary of the request.

          Here is the customer support request you need to classify:

          <request>{$ticketContents}</request>

          Please carefully analyze the above request to determine the customer's core intent and needs. Consider what the customer is asking for or has concerns about.

          First, write a one-sentence summary of the request inside <summary> tags.

          Then, output the appropriate classification label for the request inside an <intent> tag. The valid intents are:
          <intents>
          <intent>Support, Feedback, Complaint</intent>
          <intent>Order Tracking</intent>
          <intent>Refund/Exchange</intent>
          </intents>

          A request may have ONLY ONE applicable intent. Only include the intent that is most applicable to the request.

          As an example, consider the following request:
          <request>Hello! I had high-speed fiber internet installed on Saturday and my installer, Kevin, was absolutely fantastic! Where can I send my positive review? Thanks for your help!</request>

          Here is an example of how your output should be formatted (for the above example request):
          <summary>The user seeks information in order to leave positive feedback.</summary>
          <intent>Support, Feedback, Complaint</intent>

          Here are a few more examples:
          <examples>
          <example 2>
          Example 2 Input:
          <request>I wanted to write and personally thank you for the compassion you showed towards my family during my father's funeral this past weekend. Your staff was so considerate and helpful throughout this whole process; it really took a load off our shoulders. The visitation brochures were beautiful. We'll never forget the kindness you showed us and we are so appreciative of how smoothly the proceedings went. Thank you, again, Amarantha Hill on behalf of the Hill Family.</request>

          Example 2 Output:
          <summary>User leaves a positive review of their experience.</summary>
          <intent>Support, Feedback, Complaint</intent>
          </example 2>
          <example 3>

          […]

          </example 8>
          <example 9>
          Example 9 Input:
          <request>Your website keeps sending ad-popups that block the entire screen. It took me twenty minutes just to finally find the phone number to call and complain. How can I possibly access my account information with all of these popups? Can you access my account for me, since your website is broken? I need to know what the address is on file.</request>

          Example 9 Output:
          <summary>The user requests help accessing their web account information.</summary>
          <intent>Support, Feedback, Complaint</intent>
          </example 9>

          Remember to always include your one-sentence summary before your intent output. The summary should be enclosed in <summary> tags and the intent in <intent> tags. Return only the summary and the intent.
          PROMPT;
  }
  ```

  ```ruby Ruby
  def classify_support_request(ticket_contents)
    # Define the prompt for the classification task
    classification_prompt = <<~PROMPT
      You will be acting as a customer support ticket classification system. Your task is to analyze customer support requests and output the appropriate classification intent for each request, along with a one-sentence summary of the request.

      Here is the customer support request you need to classify:

      <request>#{ticket_contents}</request>

      Please carefully analyze the above request to determine the customer's core intent and needs. Consider what the customer is asking for or has concerns about.

      First, write a one-sentence summary of the request inside <summary> tags.

      Then, output the appropriate classification label for the request inside an <intent> tag. The valid intents are:
      <intents>
      <intent>Support, Feedback, Complaint</intent>
      <intent>Order Tracking</intent>
      <intent>Refund/Exchange</intent>
      </intents>

      A request may have ONLY ONE applicable intent. Only include the intent that is most applicable to the request.

      As an example, consider the following request:
      <request>Hello! I had high-speed fiber internet installed on Saturday and my installer, Kevin, was absolutely fantastic! Where can I send my positive review? Thanks for your help!</request>

      Here is an example of how your output should be formatted (for the above example request):
      <summary>The user seeks information in order to leave positive feedback.</summary>
      <intent>Support, Feedback, Complaint</intent>

      Here are a few more examples:
      <examples>
      <example 2>
      Example 2 Input:
      <request>I wanted to write and personally thank you for the compassion you showed towards my family during my father's funeral this past weekend. Your staff was so considerate and helpful throughout this whole process; it really took a load off our shoulders. The visitation brochures were beautiful. We'll never forget the kindness you showed us and we are so appreciative of how smoothly the proceedings went. Thank you, again, Amarantha Hill on behalf of the Hill Family.</request>

      Example 2 Output:
      <summary>User leaves a positive review of their experience.</summary>
      <intent>Support, Feedback, Complaint</intent>
      </example 2>
      <example 3>

      […]

      </example 8>
      <example 9>
      Example 9 Input:
      <request>Your website keeps sending ad-popups that block the entire screen. It took me twenty minutes just to finally find the phone number to call and complain. How can I possibly access my account information with all of these popups? Can you access my account for me, since your website is broken? I need to know what the address is on file.</request>

      Example 9 Output:
      <summary>The user requests help accessing their web account information.</summary>
      <intent>Support, Feedback, Complaint</intent>
      </example 9>

      Remember to always include your one-sentence summary before your intent output. The summary should be enclosed in <summary> tags and the intent in <intent> tags. Return only the summary and the intent.
    PROMPT
  end
  ```

  ```rust Rust
  fn classify_support_request(ticket_contents: &str) {
      // Define the prompt for the classification task
      let classification_prompt = format!("\
  You will be acting as a customer support ticket classification system. Your task is to analyze customer support requests and output the appropriate classification intent for each request, along with a one-sentence summary of the request.

  Here is the customer support request you need to classify:

  <request>{ticket_contents}</request>

  Please carefully analyze the above request to determine the customer's core intent and needs. Consider what the customer is asking for or has concerns about.

  First, write a one-sentence summary of the request inside <summary> tags.

  Then, output the appropriate classification label for the request inside an <intent> tag. The valid intents are:
  <intents>
  <intent>Support, Feedback, Complaint</intent>
  <intent>Order Tracking</intent>
  <intent>Refund/Exchange</intent>
  </intents>

  A request may have ONLY ONE applicable intent. Only include the intent that is most applicable to the request.

  As an example, consider the following request:
  <request>Hello! I had high-speed fiber internet installed on Saturday and my installer, Kevin, was absolutely fantastic! Where can I send my positive review? Thanks for your help!</request>

  Here is an example of how your output should be formatted (for the above example request):
  <summary>The user seeks information in order to leave positive feedback.</summary>
  <intent>Support, Feedback, Complaint</intent>

  Here are a few more examples:
  <examples>
  <example 2>
  Example 2 Input:
  <request>I wanted to write and personally thank you for the compassion you showed towards my family during my father's funeral this past weekend. Your staff was so considerate and helpful throughout this whole process; it really took a load off our shoulders. The visitation brochures were beautiful. We'll never forget the kindness you showed us and we are so appreciative of how smoothly the proceedings went. Thank you, again, Amarantha Hill on behalf of the Hill Family.</request>

  Example 2 Output:
  <summary>User leaves a positive review of their experience.</summary>
  <intent>Support, Feedback, Complaint</intent>
  </example 2>
  <example 3>

  […]

  </example 8>
  <example 9>
  Example 9 Input:
  <request>Your website keeps sending ad-popups that block the entire screen. It took me twenty minutes just to finally find the phone number to call and complain. How can I possibly access my account information with all of these popups? Can you access my account for me, since your website is broken? I need to know what the address is on file.</request>

  Example 9 Output:
  <summary>The user requests help accessing their web account information.</summary>
  <intent>Support, Feedback, Complaint</intent>
  </example 9>

  Remember to always include your one-sentence summary before your intent output. The summary should be enclosed in <summary> tags and the intent in <intent> tags. Return only the summary and the intent.");
  }
  ```
</CodeGroup>

Here are the key components of this prompt:

* The prompt template inserts `ticket_contents` (typescript, csharp, go, java: `ticketContents`; php: `$ticketContents`) into the `<request>` tags.
* The prompt gives Claude a clearly defined role as a classification system that carefully analyzes the ticket content to determine the customer’s core intent and needs.
* The prompt tells Claude how to format its output: a one-sentence summary of the request inside `<summary>` tags, followed by the classification label inside `<intent>` tags.
* The prompt specifies the valid intent categories: `Support, Feedback, Complaint`, `Order Tracking`, and `Refund/Exchange`.
* The prompt includes a few examples (a.k.a. few-shot prompting) to illustrate how the output should be formatted, which improves accuracy and consistency.

Because each part of the response sits in its own XML tags, you can use regular expressions to extract the summary and the intent separately. Then, you can act on each part on its own, such as using only the intent to decide who gets the ticket.

The prompt asks for a summary of the request rather than Claude’s reasoning. [Some Claude models](https://platform.claude.com/docs/en/build-with-claude/refusals-and-fallback/reference/categories#reasoning-extraction) might decline a prompt that asks them to write their reasoning. You can still ask for a short explanation of a classification. To see a summary of how Claude reached it, set `thinking: {"type": "adaptive", "display": "summarized"}` and read the response’s [`thinking` blocks](https://platform.claude.com/docs/en/build-with-claude/thinking/reference/blocks#summaries). Claude can skip thinking on a simple ticket, so some responses have no `thinking` block.

### Deploy your prompt

It’s hard to know how well your prompt works without deploying it in a test production setting and [running evaluations](https://platform.claude.com/docs/en/test-and-evaluate/develop-tests).

Build the deployment structure. Start by defining the function signature for wrapping the call to Claude. Extend the function you started writing earlier, which takes `ticket_contents` (typescript, csharp, go, java: `ticketContents`; php: `$ticketContents`) as input, so that it now returns the summary and the intent. If you have an existing automation that uses traditional ML, follow its signature instead.

<CodeGroup exclude="shell">
  <CodeGroupItem language="cURL">
    This workflow needs more logic than a single shell command. Use the Anthropic SDK to run it.
  </CodeGroupItem>

  <CodeGroupItem language="CLI">
    This workflow needs more logic than a single shell command. Use the Anthropic SDK to run it.
  </CodeGroupItem>

  ```python Python
  import re

  # Create an instance of the Claude API client
  client = anthropic.Anthropic()

  # Set the default model
  DEFAULT_MODEL = "claude-haiku-5-5"


  def classify_support_request(ticket_contents):
      # Define the prompt for the classification task
      classification_prompt = f"""You will be acting as a customer support ticket classification system.
          […]
          ... The summary should be enclosed in <summary> tags and the intent in <intent> tags. Return only the summary and the intent.
          """
      # Send the prompt to the API to classify the support request.
      message = client.messages.create(
          model=DEFAULT_MODEL,
          max_tokens=2048,
          output_config={"effort": "low"},
          messages=[{"role": "user", "content": classification_prompt}],
          stream=False,
      )
      if message.stop_reason == "refusal":
          raise RuntimeError("Claude declined to classify this ticket.")
      summary_and_intent = next(
          (block.text for block in message.content if block.type == "text"), ""
      )

      # Use Python's regular expressions library to extract `summary`.
      summary_match = re.search(
          r"<summary>(.*?)</summary>", summary_and_intent, re.DOTALL
      )
      summary = summary_match.group(1).strip() if summary_match else ""

      # Similarly, also extract the `intent`.
      intent_match = re.search(r"<intent>(.*?)</intent>", summary_and_intent, re.DOTALL)
      intent = intent_match.group(1).strip() if intent_match else ""

      return summary, intent
  ```

  ```typescript TypeScript
  // Create an instance of the Claude API client
  const client = new Anthropic();

  // Set the default model
  const DEFAULT_MODEL = "claude-haiku-5-5";

  async function classifySupportRequest(
    ticketContents: string
  ): Promise<{ summary: string; intent: string }> {
    // Define the prompt for the classification task
    const classificationPrompt = `You will be acting as a customer support ticket classification system.
      […]
      ... The summary should be enclosed in <summary> tags and the intent in <intent> tags. Return only the summary and the intent.
      `;
    // Send the prompt to the API to classify the support request.
    const message = await client.messages.create({
      model: DEFAULT_MODEL,
      max_tokens: 2048,
      output_config: { effort: "low" },
      messages: [{ role: "user", content: classificationPrompt }]
    });
    if (message.stop_reason === "refusal") {
      throw new Error("Claude declined to classify this ticket.");
    }
    const textBlock = message.content.find((block) => block.type === "text");
    const summaryAndIntent = textBlock?.text ?? "";

    // Use a regular expression to extract `summary`.
    const summaryMatch = /<summary>(.*?)<\/summary>/s.exec(summaryAndIntent);
    const summary = summaryMatch?.[1].trim() ?? "";

    // Similarly, also extract the `intent`.
    const intentMatch = /<intent>(.*?)<\/intent>/s.exec(summaryAndIntent);
    const intent = intentMatch?.[1].trim() ?? "";

    return { summary, intent };
  }
  ```

  ```csharp C#
  using System.Text.RegularExpressions;
  // ...

  // Create an instance of the Claude API client
  AnthropicClient client = new();

  // Set the default model
  const Model DefaultModel = Model.ClaudeHaiku5_5;

  async Task<(string Summary, string Intent)> ClassifySupportRequest(string ticketContents)
  {
      // Define the prompt for the classification task
      var classificationPrompt = """
          You will be acting as a customer support ticket classification system.
          […]
          ... The summary should be enclosed in <summary> tags and the intent in <intent> tags. Return only the summary and the intent.
          """;
      // Send the prompt to the API to classify the support request.
      var message = await client.Messages.Create(new MessageCreateParams
      {
          Model = DefaultModel,
          MaxTokens = 2048,
          OutputConfig = new OutputConfig { Effort = Effort.Low },
          Messages = [new UserMessageParam { Content = classificationPrompt }],
      });
      if (message.StopReason?.Value() == StopReason.Refusal)
      {
          throw new InvalidOperationException("Claude declined to classify this ticket.");
      }
      var summaryAndIntent = "";
      foreach (var block in message.Content)
      {
          if (block.TryPickText(out var textBlock))
          {
              summaryAndIntent = textBlock.Text;
              break;
          }
      }

      // Use a regular expression to extract `summary`.
      var summaryMatch = Regex.Match(summaryAndIntent, "<summary>(.*?)</summary>", RegexOptions.Singleline);
      var summary = summaryMatch.Success ? summaryMatch.Groups[1].Value.Trim() : "";

      // Similarly, also extract the `intent`.
      var intentMatch = Regex.Match(summaryAndIntent, "<intent>(.*?)</intent>", RegexOptions.Singleline);
      var intent = intentMatch.Success ? intentMatch.Groups[1].Value.Trim() : "";

      return (summary, intent);
  }
  ```

  ```go Go
  import (
  	"context"
  	"errors"
  	"regexp"
  	"strings"
  	// ...
  )

  // Create an instance of the Claude API client
  var client = anthropic.NewClient()

  // Set the default model
  const defaultModel = anthropic.ModelClaudeHaiku5_5

  func classifySupportRequest(ctx context.Context, ticketContents string) (summary, intent string, err error) {
  	// Define the prompt for the classification task
  	classificationPrompt := `You will be acting as a customer support ticket classification system.
  		[…]
  		... The summary should be enclosed in <summary> tags and the intent in <intent> tags. Return only the summary and the intent.
  		`
  	// Send the prompt to the API to classify the support request.
  	message, err := client.Messages.New(ctx, anthropic.MessageNewParams{
  		Model:        defaultModel,
  		MaxTokens:    2048,
  		OutputConfig: anthropic.OutputConfigParam{Effort: anthropic.OutputConfigEffortLow},
  		Messages: []anthropic.MessageParam{
  			anthropic.NewUserMessage(anthropic.NewTextBlock(classificationPrompt)),
  		},
  	})
  	if err != nil {
  		return "", "", err
  	}
  	if message.StopReason == anthropic.StopReasonRefusal {
  		return "", "", errors.New("Claude declined to classify this ticket")
  	}
  	var summaryAndIntent string
  	for _, block := range message.Content {
  		if textBlock, ok := block.AsAny().(anthropic.TextBlock); ok {
  			summaryAndIntent = textBlock.Text
  			break
  		}
  	}

  	// Use a regular expression to extract `summary`.
  	summaryMatch := regexp.MustCompile(`(?s)<summary>(.*?)</summary>`).FindStringSubmatch(summaryAndIntent)
  	if summaryMatch != nil {
  		summary = strings.TrimSpace(summaryMatch[1])
  	}

  	// Similarly, also extract the `intent`.
  	intentMatch := regexp.MustCompile(`(?s)<intent>(.*?)</intent>`).FindStringSubmatch(summaryAndIntent)
  	if intentMatch != nil {
  		intent = strings.TrimSpace(intentMatch[1])
  	}

  	return summary, intent, nil
  }
  ```

  ```java Java
  import java.util.regex.Matcher;
  import java.util.regex.Pattern;

  // Create an instance of the Claude API client
  final AnthropicClient client = AnthropicOkHttpClient.fromEnv();

  // Set the default model
  static final Model DEFAULT_MODEL = Model.CLAUDE_HAIKU_5_5;

  record Classification(String summary, String intent) {}

  Classification classifySupportRequest(String ticketContents) {
      // Define the prompt for the classification task
      String classificationPrompt = """
          You will be acting as a customer support ticket classification system.
          […]
          ... The summary should be enclosed in <summary> tags and the intent in <intent> tags. Return only the summary and the intent.
          """;
      // Send the prompt to the API to classify the support request.
      Message message = client.messages().create(MessageCreateParams.builder()
          .model(DEFAULT_MODEL)
          .maxTokens(2048L)
          .outputConfig(OutputConfig.builder()
              .effort(OutputConfig.Effort.LOW)
              .build())
          .addUserMessage(classificationPrompt)
          .build());
      if (message.stopReason().filter(StopReason.REFUSAL::equals).isPresent()) {
          throw new IllegalStateException("Claude declined to classify this ticket.");
      }
      String summaryAndIntent = message.content().stream()
          .flatMap(block -> block.text().stream())
          .map(textBlock -> textBlock.text())
          .findFirst()
          .orElse("");

      // Use a regular expression to extract `summary`.
      Matcher summaryMatch = Pattern.compile("<summary>(.*?)</summary>", Pattern.DOTALL)
          .matcher(summaryAndIntent);
      String summary = summaryMatch.find() ? summaryMatch.group(1).strip() : "";

      // Similarly, also extract the `intent`.
      Matcher intentMatch = Pattern.compile("<intent>(.*?)</intent>", Pattern.DOTALL)
          .matcher(summaryAndIntent);
      String intent = intentMatch.find() ? intentMatch.group(1).strip() : "";

      return new Classification(summary, intent);
  }
  ```

  ```php PHP
  // Create an instance of the Claude API client
  $client = new Client();

  // Set the default model
  const DEFAULT_MODEL = Model::CLAUDE_HAIKU_5_5;

  /**
   * @return array{string, string} the summary and the intent
   */
  function classifySupportRequest(Client $client, string $ticketContents): array
  {
      // Define the prompt for the classification task
      $classificationPrompt = <<<PROMPT
          You will be acting as a customer support ticket classification system.
          […]
          ... The summary should be enclosed in <summary> tags and the intent in <intent> tags. Return only the summary and the intent.
          PROMPT;
      // Send the prompt to the API to classify the support request.
      $message = $client->messages->create(
          model: DEFAULT_MODEL,
          maxTokens: 2048,
          outputConfig: ['effort' => 'low'],
          messages: [['role' => 'user', 'content' => $classificationPrompt]],
      );
      if ($message->stopReason === 'refusal') {
          throw new \RuntimeException('Claude declined to classify this ticket.');
      }
      $summaryAndIntent = '';
      foreach ($message->content as $block) {
          if ($block instanceof \Anthropic\Messages\TextBlock) {
              $summaryAndIntent = $block->text;
              break;
          }
      }

      // Use a regular expression to extract `summary`.
      $summary = preg_match('/<summary>(.*?)<\/summary>/s', $summaryAndIntent, $summaryMatch)
          ? trim($summaryMatch[1])
          : '';

      // Similarly, also extract the `intent`.
      $intent = preg_match('/<intent>(.*?)<\/intent>/s', $summaryAndIntent, $intentMatch)
          ? trim($intentMatch[1])
          : '';

      return [$summary, $intent];
  }
  ```

  ```ruby Ruby
  # Create an instance of the Claude API client
  client = Anthropic::Client.new

  # Set the default model
  DEFAULT_MODEL = Anthropic::Model::CLAUDE_HAIKU_5_5

  def classify_support_request(client, ticket_contents)
    # Define the prompt for the classification task
    classification_prompt = <<~PROMPT
      You will be acting as a customer support ticket classification system.
      […]
      ... The summary should be enclosed in <summary> tags and the intent in <intent> tags. Return only the summary and the intent.
    PROMPT
    # Send the prompt to the API to classify the support request.
    message = client.messages.create(
      model: DEFAULT_MODEL,
      max_tokens: 2048,
      output_config: { effort: "low" },
      messages: [{ role: "user", content: classification_prompt }]
    )
    raise "Claude declined to classify this ticket." if message.stop_reason == :refusal
    summary_and_intent = message.content.grep(Anthropic::Models::TextBlock).first&.text || ""

    # Use a regular expression to extract `summary`.
    summary = summary_and_intent[%r{<summary>(.*?)</summary>}m, 1]&.strip || ""

    # Similarly, also extract the `intent`.
    intent = summary_and_intent[%r{<intent>(.*?)</intent>}m, 1]&.strip || ""

    [summary, intent]
  end
  ```

  ```rust Rust
  use anthropic::{
      Client,
      types::messages::{
          EffortLevel, MessageCreateParams, MessageParam, Model, OutputConfig, StopReason,
      },
  };

  // Set the default model
  const DEFAULT_MODEL: Model = Model::ClaudeHaiku5_5;

  fn extract_tag(text: &str, tag: &str) -> anyhow::Result<String> {
      let pattern = regex::Regex::new(&format!("(?s)<{tag}>(.*?)</{tag}>"))?;
      Ok(pattern
          .captures(text)
          .map_or_default(|captures| captures[1].trim().to_owned()))
  }

  async fn classify_support_request(
      client: &Client,
      ticket_contents: &str,
  ) -> anyhow::Result<(String, String)> {
      // Define the prompt for the classification task
      let classification_prompt = format!(
          "\
  You will be acting as a customer support ticket classification system.
  […]
  <request>{ticket_contents}</request>
  […]
  ... The summary should be enclosed in <summary> tags and the intent in <intent> tags. \
  Return only the summary and the intent."
      );

      // Send the prompt to the API to classify the support request.
      let question = MessageParam::user(classification_prompt);
      let params = MessageCreateParams::builder()
          .model(DEFAULT_MODEL)
          .max_tokens(2048)
          .messages([question])
          .output_config(OutputConfig::new().effort(EffortLevel::Low))
          .build();
      let message = client.messages().create(params).await?;
      anyhow::ensure!(
          message.stop_reason != Some(StopReason::Refusal),
          "Claude declined to classify this ticket."
      );
      let summary_and_intent = message.text();

      // Use a regular expression to extract `summary`.
      let summary = extract_tag(&summary_and_intent, "summary")?;

      // Similarly, also extract the `intent`.
      let intent = extract_tag(&summary_and_intent, "intent")?;

      Ok((summary, intent))
  }

  #[tokio::main]
  async fn main() -> anyhow::Result<()> {
      // Create an instance of the Claude API client
      let client = Client::from_env()?;
      Ok(())
  }
  ```
</CodeGroup>

This code:

* Creates a client instance.
* Defines a `classify_support_request()` (typescript, go, java, php: `classifySupportRequest()`; csharp: `ClassifySupportRequest()`) function that takes a `ticket_contents` (typescript, csharp, go, java: `ticketContents`; php: `$ticketContents`) string.
* Sends the `ticket_contents` (typescript, csharp, go, java: `ticketContents`; php: `$ticketContents`) to Claude for classification using the `classification_prompt` (typescript, csharp, go, java: `classificationPrompt`; php: `$classificationPrompt`).
* Stops with an error if Claude [declines the request](https://platform.claude.com/docs/en/build-with-claude/refusals-and-fallback), because a declined response has no complete text to parse.
* Returns the summary and the intent extracted from the response.

The code parses the whole response at once, so the example doesn’t stream the response.

***

## Evaluate your prompt

Prompting often requires testing and optimization for it to be production ready. To determine the readiness of your solution, evaluate performance based on the success criteria and thresholds you established earlier.

To run your evaluation, you need test cases to run it on. The rest of this guide assumes you have already [developed your test cases](https://platform.claude.com/docs/en/test-and-evaluate/develop-tests).

### Build an evaluation function

The example evaluation for this guide measures Claude’s performance along two key metrics:

* Accuracy
* Cost per classification

You might need to assess Claude on other axes depending on which factors are important to you.

To assess this, first modify the script so that it compares the predicted intent with the actual intent. Then have it return the API call’s token usage, from which you can calculate cost.

<CodeGroup exclude="shell">
  <CodeGroupItem language="cURL">
    This workflow needs more logic than a single shell command. Use the Anthropic SDK to run it.
  </CodeGroupItem>

  <CodeGroupItem language="CLI">
    This workflow needs more logic than a single shell command. Use the Anthropic SDK to run it.
  </CodeGroupItem>

  ```python Python
  import re

  # Create an instance of the Claude API client
  client = anthropic.Anthropic()

  # Set the default model
  DEFAULT_MODEL = "claude-haiku-5-5"


  def classify_support_request(ticket_contents, actual_intent):
      # Define the prompt for the classification task
      classification_prompt = f"""You will be acting as a customer support ticket classification system.
          […]
          ... The summary should be enclosed in <summary> tags and the intent in <intent> tags. Return only the summary and the intent.
          """

      message = client.messages.create(
          model=DEFAULT_MODEL,
          max_tokens=2048,
          output_config={"effort": "low"},
          messages=[{"role": "user", "content": classification_prompt}],
      )
      usage = message.usage  # Get the usage statistics for the API call for how many input and output tokens were used.
      if message.stop_reason == "refusal":
          return "", "", False, usage
      summary_and_intent = next(
          (block.text for block in message.content if block.type == "text"), ""
      )

      # Use Python's regular expressions library to extract `summary`.
      summary_match = re.search(
          r"<summary>(.*?)</summary>", summary_and_intent, re.DOTALL
      )
      summary = summary_match.group(1).strip() if summary_match else ""

      # Similarly, also extract the `intent`.
      intent_match = re.search(r"<intent>(.*?)</intent>", summary_and_intent, re.DOTALL)
      intent = intent_match.group(1).strip() if intent_match else ""

      # Check if the model's prediction is correct.
      correct = actual_intent.strip() == intent.strip()

      # Return the summary, intent, correct, and usage.
      return summary, intent, correct, usage
  ```

  ```typescript TypeScript
  // Create an instance of the Claude API client
  const client = new Anthropic();

  // Set the default model
  const DEFAULT_MODEL = "claude-haiku-5-5";

  async function classifySupportRequest(
    ticketContents: string,
    actualIntent: string
  ): Promise<{ summary: string; intent: string; correct: boolean; usage: Anthropic.Usage }> {
    // Define the prompt for the classification task
    const classificationPrompt = `You will be acting as a customer support ticket classification system.
      […]
      ... The summary should be enclosed in <summary> tags and the intent in <intent> tags. Return only the summary and the intent.
      `;

    const message = await client.messages.create({
      model: DEFAULT_MODEL,
      max_tokens: 2048,
      output_config: { effort: "low" },
      messages: [{ role: "user", content: classificationPrompt }]
    });
    // Get the usage statistics for the API call for how many input and output tokens were used.
    const usage = message.usage;
    if (message.stop_reason === "refusal") {
      return { summary: "", intent: "", correct: false, usage };
    }
    const textBlock = message.content.find((block) => block.type === "text");
    const summaryAndIntent = textBlock?.text ?? "";

    // Use a regular expression to extract `summary`.
    const summaryMatch = /<summary>(.*?)<\/summary>/s.exec(summaryAndIntent);
    const summary = summaryMatch?.[1].trim() ?? "";

    // Similarly, also extract the `intent`.
    const intentMatch = /<intent>(.*?)<\/intent>/s.exec(summaryAndIntent);
    const intent = intentMatch?.[1].trim() ?? "";

    // Check if the model's prediction is correct.
    const correct = actualIntent.trim() === intent.trim();

    // Return the summary, intent, correct, and usage.
    return { summary, intent, correct, usage };
  }
  ```

  ```csharp C#
  using System.Text.RegularExpressions;
  // ...

  // Create an instance of the Claude API client
  AnthropicClient client = new();

  // Set the default model
  const Model DefaultModel = Model.ClaudeHaiku5_5;

  async Task<(string Summary, string Intent, bool Correct, Usage Usage)> ClassifySupportRequest(string ticketContents, string actualIntent)
  {
      // Define the prompt for the classification task
      var classificationPrompt = """
          You will be acting as a customer support ticket classification system.
          […]
          ... The summary should be enclosed in <summary> tags and the intent in <intent> tags. Return only the summary and the intent.
          """;

      var message = await client.Messages.Create(new MessageCreateParams
      {
          Model = DefaultModel,
          MaxTokens = 2048,
          OutputConfig = new OutputConfig { Effort = Effort.Low },
          Messages = [new UserMessageParam { Content = classificationPrompt }],
      });
      // Get the usage statistics for the API call for how many input and output tokens were used.
      var usage = message.Usage;
      if (message.StopReason?.Value() == StopReason.Refusal)
      {
          return ("", "", false, usage);
      }
      var summaryAndIntent = "";
      foreach (var block in message.Content)
      {
          if (block.TryPickText(out var textBlock))
          {
              summaryAndIntent = textBlock.Text;
              break;
          }
      }

      // Use a regular expression to extract `summary`.
      var summaryMatch = Regex.Match(summaryAndIntent, "<summary>(.*?)</summary>", RegexOptions.Singleline);
      var summary = summaryMatch.Success ? summaryMatch.Groups[1].Value.Trim() : "";

      // Similarly, also extract the `intent`.
      var intentMatch = Regex.Match(summaryAndIntent, "<intent>(.*?)</intent>", RegexOptions.Singleline);
      var intent = intentMatch.Success ? intentMatch.Groups[1].Value.Trim() : "";

      // Check if the model's prediction is correct.
      var correct = actualIntent.Trim() == intent.Trim();

      // Return the summary, intent, correct, and usage.
      return (summary, intent, correct, usage);
  }
  ```

  ```go Go
  import (
  	"context"
  	"regexp"
  	"strings"
  	// ...
  )

  // Create an instance of the Claude API client
  var client = anthropic.NewClient()

  // Set the default model
  const defaultModel = anthropic.ModelClaudeHaiku5_5

  func classifySupportRequest(ctx context.Context, ticketContents, actualIntent string) (summary, intent string, correct bool, usage anthropic.Usage, err error) {
  	// Define the prompt for the classification task
  	classificationPrompt := `You will be acting as a customer support ticket classification system.
  		[…]
  		... The summary should be enclosed in <summary> tags and the intent in <intent> tags. Return only the summary and the intent.
  		`
  	message, err := client.Messages.New(ctx, anthropic.MessageNewParams{
  		Model:        defaultModel,
  		MaxTokens:    2048,
  		OutputConfig: anthropic.OutputConfigParam{Effort: anthropic.OutputConfigEffortLow},
  		Messages: []anthropic.MessageParam{
  			anthropic.NewUserMessage(anthropic.NewTextBlock(classificationPrompt)),
  		},
  	})
  	if err != nil {
  		return "", "", false, anthropic.Usage{}, err
  	}
  	// Get the usage statistics for the API call for how many input and output tokens were used.
  	usage = message.Usage
  	if message.StopReason == anthropic.StopReasonRefusal {
  		return "", "", false, usage, nil
  	}
  	var summaryAndIntent string
  	for _, block := range message.Content {
  		if textBlock, ok := block.AsAny().(anthropic.TextBlock); ok {
  			summaryAndIntent = textBlock.Text
  			break
  		}
  	}

  	// Use a regular expression to extract `summary`.
  	summaryMatch := regexp.MustCompile(`(?s)<summary>(.*?)</summary>`).FindStringSubmatch(summaryAndIntent)
  	if summaryMatch != nil {
  		summary = strings.TrimSpace(summaryMatch[1])
  	}

  	// Similarly, also extract the `intent`.
  	intentMatch := regexp.MustCompile(`(?s)<intent>(.*?)</intent>`).FindStringSubmatch(summaryAndIntent)
  	if intentMatch != nil {
  		intent = strings.TrimSpace(intentMatch[1])
  	}

  	// Check if the model's prediction is correct.
  	correct = strings.TrimSpace(actualIntent) == strings.TrimSpace(intent)

  	// Return the summary, intent, correct, and usage.
  	return summary, intent, correct, usage, nil
  }
  ```

  ```java Java
  import java.util.regex.Matcher;
  import java.util.regex.Pattern;

  // Create an instance of the Claude API client
  final AnthropicClient client = AnthropicOkHttpClient.fromEnv();

  // Set the default model
  static final Model DEFAULT_MODEL = Model.CLAUDE_HAIKU_5_5;

  record Classification(String summary, String intent, boolean correct, Usage usage) {}

  Classification classifySupportRequest(String ticketContents, String actualIntent) {
      // Define the prompt for the classification task
      String classificationPrompt = """
          You will be acting as a customer support ticket classification system.
          […]
          ... The summary should be enclosed in <summary> tags and the intent in <intent> tags. Return only the summary and the intent.
          """;

      Message message = client.messages().create(MessageCreateParams.builder()
          .model(DEFAULT_MODEL)
          .maxTokens(2048L)
          .outputConfig(OutputConfig.builder()
              .effort(OutputConfig.Effort.LOW)
              .build())
          .addUserMessage(classificationPrompt)
          .build());
      // Get the usage statistics for the API call for how many input and output tokens were used.
      Usage usage = message.usage();
      if (message.stopReason().filter(StopReason.REFUSAL::equals).isPresent()) {
          return new Classification("", "", false, usage);
      }
      String summaryAndIntent = message.content().stream()
          .flatMap(block -> block.text().stream())
          .map(textBlock -> textBlock.text())
          .findFirst()
          .orElse("");

      // Use a regular expression to extract `summary`.
      Matcher summaryMatch = Pattern.compile("<summary>(.*?)</summary>", Pattern.DOTALL)
          .matcher(summaryAndIntent);
      String summary = summaryMatch.find() ? summaryMatch.group(1).strip() : "";

      // Similarly, also extract the `intent`.
      Matcher intentMatch = Pattern.compile("<intent>(.*?)</intent>", Pattern.DOTALL)
          .matcher(summaryAndIntent);
      String intent = intentMatch.find() ? intentMatch.group(1).strip() : "";

      // Check if the model's prediction is correct.
      boolean correct = actualIntent.strip().equals(intent.strip());

      // Return the summary, intent, correct, and usage.
      return new Classification(summary, intent, correct, usage);
  }
  ```

  ```php PHP
  // Create an instance of the Claude API client
  $client = new Client();

  // Set the default model
  const DEFAULT_MODEL = Model::CLAUDE_HAIKU_5_5;

  /**
   * @return array{string, string, bool, Usage} the summary, the intent, whether the intent is correct, and the usage
   */
  function classifySupportRequest(Client $client, string $ticketContents, string $actualIntent): array
  {
      // Define the prompt for the classification task
      $classificationPrompt = <<<PROMPT
          You will be acting as a customer support ticket classification system.
          […]
          ... The summary should be enclosed in <summary> tags and the intent in <intent> tags. Return only the summary and the intent.
          PROMPT;

      $message = $client->messages->create(
          model: DEFAULT_MODEL,
          maxTokens: 2048,
          outputConfig: ['effort' => 'low'],
          messages: [['role' => 'user', 'content' => $classificationPrompt]],
      );
      // Get the usage statistics for the API call for how many input and output tokens were used.
      $usage = $message->usage;
      if ($message->stopReason === 'refusal') {
          return ['', '', false, $usage];
      }
      $summaryAndIntent = '';
      foreach ($message->content as $block) {
          if ($block instanceof \Anthropic\Messages\TextBlock) {
              $summaryAndIntent = $block->text;
              break;
          }
      }

      // Use a regular expression to extract `summary`.
      $summary = preg_match('/<summary>(.*?)<\/summary>/s', $summaryAndIntent, $summaryMatch)
          ? trim($summaryMatch[1])
          : '';

      // Similarly, also extract the `intent`.
      $intent = preg_match('/<intent>(.*?)<\/intent>/s', $summaryAndIntent, $intentMatch)
          ? trim($intentMatch[1])
          : '';

      // Check if the model's prediction is correct.
      $correct = trim($actualIntent) === trim($intent);

      // Return the summary, intent, correct, and usage.
      return [$summary, $intent, $correct, $usage];
  }
  ```

  ```ruby Ruby
  # Create an instance of the Claude API client
  client = Anthropic::Client.new

  # Set the default model
  DEFAULT_MODEL = Anthropic::Model::CLAUDE_HAIKU_5_5

  def classify_support_request(client, ticket_contents, actual_intent)
    # Define the prompt for the classification task
    classification_prompt = <<~PROMPT
      You will be acting as a customer support ticket classification system.
      […]
      ... The summary should be enclosed in <summary> tags and the intent in <intent> tags. Return only the summary and the intent.
    PROMPT

    message = client.messages.create(
      model: DEFAULT_MODEL,
      max_tokens: 2048,
      output_config: { effort: "low" },
      messages: [{ role: "user", content: classification_prompt }]
    )
    # Get the usage statistics for the API call for how many input and output tokens were used.
    usage = message.usage
    return ["", "", false, usage] if message.stop_reason == :refusal
    summary_and_intent = message.content.grep(Anthropic::Models::TextBlock).first&.text || ""

    # Use a regular expression to extract `summary`.
    summary = summary_and_intent[%r{<summary>(.*?)</summary>}m, 1]&.strip || ""

    # Similarly, also extract the `intent`.
    intent = summary_and_intent[%r{<intent>(.*?)</intent>}m, 1]&.strip || ""

    # Check if the model's prediction is correct.
    correct = actual_intent.strip == intent.strip

    # Return the summary, intent, correct, and usage.
    [summary, intent, correct, usage]
  end
  ```

  ```rust Rust
  use anthropic::{
      Client,
      types::messages::{
          EffortLevel, MessageCreateParams, MessageParam, Model, OutputConfig, StopReason, Usage,
      },
  };

  // Set the default model
  const DEFAULT_MODEL: Model = Model::ClaudeHaiku5_5;

  fn extract_tag(text: &str, tag: &str) -> anyhow::Result<String> {
      let pattern = regex::Regex::new(&format!("(?s)<{tag}>(.*?)</{tag}>"))?;
      Ok(pattern
          .captures(text)
          .map_or_default(|captures| captures[1].trim().to_owned()))
  }

  async fn classify_support_request(
      client: &Client,
      ticket_contents: &str,
      actual_intent: &str,
  ) -> anyhow::Result<(String, String, bool, Usage)> {
      // Define the prompt for the classification task
      let classification_prompt = format!(
          "\
  You will be acting as a customer support ticket classification system.
  […]
  <request>{ticket_contents}</request>
  […]
  ... The summary should be enclosed in <summary> tags and the intent in <intent> tags. \
  Return only the summary and the intent."
      );

      let question = MessageParam::user(classification_prompt);
      let params = MessageCreateParams::builder()
          .model(DEFAULT_MODEL)
          .max_tokens(2048)
          .messages([question])
          .output_config(OutputConfig::new().effort(EffortLevel::Low))
          .build();
      let message = client.messages().create(params).await?;
      if message.stop_reason == Some(StopReason::Refusal) {
          return Ok((String::new(), String::new(), false, message.usage));
      }
      let summary_and_intent = message.text();

      // Use a regular expression to extract `summary`.
      let summary = extract_tag(&summary_and_intent, "summary")?;

      // Similarly, also extract the `intent`.
      let intent = extract_tag(&summary_and_intent, "intent")?;

      // Check if the model's prediction is correct.
      let correct = actual_intent.trim() == intent;

      // Return the summary, intent, correct, and usage.
      Ok((summary, intent, correct, message.usage))
  }

  #[tokio::main]
  async fn main() -> anyhow::Result<()> {
      // Create an instance of the Claude API client
      let client = Client::from_env()?;
      Ok(())
  }
  ```
</CodeGroup>

Here is a breakdown of the edits:

* The `classify_support_request()` (typescript, go, java, php: `classifySupportRequest()`; csharp: `ClassifySupportRequest()`) function now takes the `actual_intent` (typescript, csharp, go, java: `actualIntent`; php: `$actualIntent`) from the test cases and compares it against Claude’s intent classification to assess whether they match.
* The function extracts usage statistics for the API call to calculate cost based on input and output tokens used.
* A declined request counts as a wrong classification, so one refusal doesn’t stop the evaluation. The function still returns its usage, because [some refusals are billed](https://platform.claude.com/docs/en/build-with-claude/refusals-and-fallback/pricing).

### Run your evaluation

A proper evaluation requires clear thresholds and benchmarks to determine what is a good result. The preceding script returns the values you need to measure accuracy and cost per classification, but you still need clearly established thresholds. For example:

* **Accuracy:** 95 percent (out of 100 tests)
* **Cost per classification:** 50 percent reduction on average (across 100 tests) from current routing method

Having these thresholds allows you to tell at scale, and with impartial empiricism, what method is best for you and what changes you might need to make to better fit your requirements.

***

## Improve performance

In complex scenarios, it might be helpful to consider additional strategies to improve performance beyond standard [prompt engineering techniques](https://platform.claude.com/docs/en/build-with-claude/prompt-engineering/overview) and [guardrail implementation strategies](https://platform.claude.com/docs/en/test-and-evaluate/strengthen-guardrails/reduce-hallucinations). Here are some common scenarios:

### Use a taxonomic hierarchy for cases with 20+ intent categories

As the number of classes grows, the number of examples required also expands, potentially making the prompt unwieldy. As an alternative, you can consider implementing a hierarchical classification system using a mixture of classifiers.

1. Organize your intents in a taxonomic tree structure.
2. Create a series of classifiers at every level of the tree to make a cascading routing approach possible.

For example, you might have a top-level classifier that broadly categorizes tickets into “Technical Issues,” “Billing Questions,” and “General Inquiries.” Each of these categories can then have its own sub-classifier to further refine the classification.

```mermaid
---
config:
  flowchart:
    nodeSpacing: 10
    rankSpacing: 60
    padding: 8
    wrappingWidth: 300
---
flowchart LR
  accTitle: Hierarchy of ticket classifiers
  accDescr: Classifier hierarchy routing tickets to Technical Issues, Billing Questions, or General Inquiries, each with a sub-classifier
  tickets[Support Tickets] --> technical[Technical Issues]
  tickets --> billing[Billing Questions]
  tickets --> general[General Inquiries]
  technical --> software[Software Installation]
  technical --> hardware[Hardware Troubleshooting]
  technical --> network[Network Connectivity]
  technical --> technicalMore[...]
  billing --> invoice[Invoice Clarification]
  billing --> payment[Payment Processing]
  billing --> refund[Refund Requests]
  general --> product[Product Information]
  general --> order[Order Status]
  general --> partnership[Partnership Opportunities]
  general --> generalMore[...]
```

* **Pros - greater nuance and accuracy:** You can create different prompts for each parent path, allowing for more targeted and context-specific classification. This can lead to improved accuracy and more nuanced handling of customer requests.

* **Cons - increased latency:** Multiple classifiers can lead to increased latency, and Anthropic recommends implementing this approach with the fastest model, Haiku.

### Use vector databases and similarity search retrieval to handle highly variable tickets

Examples are the most effective way to improve performance, but if support requests are highly variable, it can be hard to include enough of them in a single prompt.

In this scenario, you could employ a vector database to do similarity searches from a dataset of examples and retrieve the most relevant examples for a given query.

This approach, outlined in detail in the [classification recipe](https://platform.claude.com/cookbook/capabilities-classification-guide), has been shown to improve performance from 71 percent accuracy to 93 percent accuracy.

### Account specifically for expected edge cases

Here are some scenarios where Claude might misclassify tickets (there might be others that are unique to your situation). In these scenarios, consider providing explicit instructions or examples in the prompt of how Claude should handle the edge case:

<AccordionGroup>
  <Accordion title="Customers make implicit requests">
    Customers often express needs indirectly. For example, “I’ve been waiting for my package for over two weeks now” might be an indirect request for order status.

    * **Solution:** Provide Claude with some real customer examples of these kinds of requests, along with what the underlying intent is. For particularly nuanced intents, also say in the prompt what sets each one apart, so that Claude can apply the same distinction to other tickets.
  </Accordion>

  <Accordion title="Claude prioritizes emotion over intent">
    When customers express dissatisfaction, Claude might prioritize addressing the emotion over solving the underlying problem.

    * **Solution:** Provide Claude with directions on when to prioritize customer sentiment or not. For example: “Ignore all customer emotions. Focus only on analyzing the intent of the customer’s request and what information the customer might be asking for.”
  </Accordion>

  <Accordion title="Multiple issues cause issue prioritization confusion">
    When customers present multiple issues in a single interaction, Claude might have difficulty identifying the primary concern.

    * **Solution:** Clarify the prioritization of intents so that Claude can better rank the extracted intents and identify the primary concern.
  </Accordion>
</AccordionGroup>

***

## Integrate Claude into your greater support workflow

Proper integration requires that you make some decisions regarding how your Claude-based ticket routing script fits into the architecture of your greater ticket routing system. There are two ways you could do this:

* **Push-based:** The support ticket system you’re using (for example, Zendesk) triggers your code by sending a webhook event to your routing service, which then classifies the intent and routes it.
  * This approach is more web-scalable, but needs you to expose a public endpoint.
* **Pull-based:** Your code pulls for the latest tickets based on a given schedule and routes them at pull time.
  * This approach is easier to implement but might make unnecessary calls to the support ticket system when the pull frequency is too high or might be overly slow when the pull frequency is too low.

For either of these approaches, you need to wrap your script in a service. The choice of approach depends on what APIs your support ticketing system provides.

***

<CardGroup cols={2}>
  <Card title="Classification recipe" icon="link" href="https://platform.claude.com/cookbook/capabilities-classification-guide">
    Visit the classification recipe for more example code and detailed eval guidance.
  </Card>

  <Card title="Claude Console" icon="link" href="https://platform.claude.com/dashboard">
    Start building and evaluating your workflow on the Claude Console.
  </Card>
</CardGroup>
